---
title: Prompt engineering overview
url: https://platform.claude.com/docs/en/build-with-claude/prompt-engineering/overview
description: Learn when prompt engineering is the right solution, and find Claude prompting techniques and interactive tutorials.
---

## Before prompt engineering

This guide assumes that you have:

1. A clear definition of the success criteria for your use case
2. Some ways to empirically test against those criteria
3. A first draft prompt you want to improve

If not, spend time establishing that first. See [Define success criteria and build evaluations](https://platform.claude.com/docs/en/test-and-evaluate/develop-tests) for tips and guidance.

<CardGroup cols={2}>
  <Card title="Prompt generator notebook" icon="link" href="https://colab.research.google.com/github/anthropics/claude-cookbooks/blob/main/misc/metaprompt.ipynb">
    Don’t have a first draft prompt? Generate one with the metaprompt recipe from the Claude Cookbook.
  </Card>

  <Card title="Prompting best practices" icon="link" href="https://platform.claude.com/docs/en/build-with-claude/prompt-engineering/claude-prompting-best-practices">
    For model-specific tuning guidance for Claude’s latest models, start here.
  </Card>
</CardGroup>

***

## When to prompt engineer

This guide focuses on success criteria that are controllable through prompt engineering. Not every success criterion or failing eval is best solved by prompt engineering. For example, you can sometimes improve latency and cost more easily by choosing a different model.

***

## How to prompt engineer

All prompting techniques (from clarity and examples to XML structuring, role prompting, thinking, and prompt chaining) are covered in [Prompting best practices](https://platform.claude.com/docs/en/build-with-claude/prompt-engineering/claude-prompting-best-practices). That’s the living reference; start there.

For general prompt engineering craft beyond Claude-specific techniques, see the blog post on [best practices for prompt engineering](https://claude.com/blog/best-practices-for-prompt-engineering).

***

## Prompt engineering tutorial

If you’re an interactive learner, you can start with the interactive tutorials instead!

<CardGroup cols={2}>
  <Card title="GitHub prompting tutorial" icon="link" href="https://github.com/anthropics/prompt-eng-interactive-tutorial">
    An example-filled tutorial on prompt engineering fundamentals. It was written for Claude 3 models, so follow Prompting best practices where the two differ.
  </Card>

  <Card title="Google Sheets prompting tutorial" icon="link" href="https://docs.google.com/spreadsheets/d/19jzLgRruG9kjUQNKtCg1ZjdD6l6weA6qRXG5zLIAhC8">
    A lighter-weight version of the prompt engineering tutorial, as an interactive spreadsheet.
  </Card>
</CardGroup>