---
title: Prompting best practices
url: https://platform.claude.com/docs/en/build-with-claude/prompt-engineering/claude-prompting-best-practices
description: Comprehensive guide to prompt engineering techniques for Claude's latest models, covering clarity, examples, XML structuring, thinking, and agentic systems.
---

This is the prompt engineering reference for current Claude models, including Claude 4.6 and later models and Claude Haiku 4.5. It has three parts:

* **[Model-specific guidance](https://platform.claude.com/docs/en/build-with-claude/prompt-engineering/claude-prompting-best-practices#model-specific-guidance):** Where a single model behaves differently and what to change in your prompt.
* **[General techniques](https://platform.claude.com/docs/en/build-with-claude/prompt-engineering/claude-prompting-best-practices#general-principles):** General principles, output and formatting, tool use, thinking, agentic systems, and capability-specific tips.
* **[Migration considerations](https://platform.claude.com/docs/en/build-with-claude/prompt-engineering/claude-prompting-best-practices#migration-considerations):** What to change in prompts written for earlier generations.

To compare models’ capabilities, see [Models overview](https://platform.claude.com/docs/en/models/overview). For the API changes between models, see [Migration guides](https://platform.claude.com/docs/en/about-claude/models/migration-guide).

## Model-specific guidance

Each of these models has its own prompting page. Read the one for your model first, then the techniques that follow.

| Guide | What’s different |
| ----- | ----- |
| [Prompting Claude Fable 5.2](https://platform.claude.com/docs/en/build-with-claude/prompt-engineering/prompting-claude-fable-5-2)<br />(also Claude Mythos 5.2) | Differences from earlier models: effort calibration, finishing long tasks, approvals, code ownership, user-facing progress updates, subagent delegation, caution that builds up, prompts and harnesses designed for earlier models, final reports, and safeguard refusals. |
| [Prompting Claude Fable 5.1](https://platform.claude.com/docs/en/build-with-claude/prompt-engineering/prompting-claude-fable-5-1)<br />(also Claude Mythos 5.1) | Differences from Claude Fable 5: effort levels, finishing long tasks, user-facing progress updates, passing thinking blocks back unchanged, tool-call batching in agent loops, search triggering at low effort, formatting, and writing density. |
| [Prompting Claude Fable 5](https://platform.claude.com/docs/en/build-with-claude/prompt-engineering/prompting-claude-fable-5)<br />(also Claude Mythos 5) | Differences from Claude Opus 4.8: effort levels, instruction following, long-run progress claims, memory systems, and the `reasoning_extraction` refusal category. |
| [Prompting Claude Sonnet 5.6](https://platform.claude.com/docs/en/build-with-claude/prompt-engineering/prompting-claude-sonnet-5-6) | Effort, reducing thinking, unrequested changes, research and long agent tasks, computer use, progress updates and reports, system prompt rules, formatting instructions, and safeguard refusals. |
| [Prompting Claude Sonnet 5.5](https://platform.claude.com/docs/en/build-with-claude/prompt-engineering/prompting-claude-sonnet-5-5) | Differences from Claude Sonnet 5: effort calibration, initiative and scope, running without up-front thinking, JSON output on reasoning tasks, user-facing progress updates, tool use in chat, mid-turn user messages, verification on coding tasks, tool-call handling, complex visual inputs, and safeguard refusals. |
| [Prompting Claude Sonnet 5](https://platform.claude.com/docs/en/build-with-claude/prompt-engineering/prompting-claude-sonnet-5) | Differences from Claude Sonnet 4.6: response length, effort and thinking-depth calibration, tool use triggering, literal instruction following, and design and frontend defaults. |
| [Prompting Claude Opus 5.6](https://platform.claude.com/docs/en/build-with-claude/prompt-engineering/prompting-claude-opus-5-6) | Differences from Claude Opus 5.5: effort, research and long agent tasks, progress updates, the detail and length of written work, and safeguard refusals. |
| [Prompting Claude Opus 5.5](https://platform.claude.com/docs/en/build-with-claude/prompt-engineering/prompting-claude-opus-5-5) | Differences from Claude Opus 5: effort calibration, prompts written for thinking disabled, user-facing progress updates, safeguard refusals, and tools for complex visual inputs. |
| [Prompting Claude Opus 5](https://platform.claude.com/docs/en/build-with-claude/prompt-engineering/prompting-claude-opus-5) | Differences from prior Opus models: response length and verbosity, user-facing progress updates, written deliverable length, task scope and over-verification, subagent control, and self-correction. |
| [Prompting Claude Opus 4.8](https://platform.claude.com/docs/en/build-with-claude/prompt-engineering/prompting-claude-opus-4-8) | Response length, effort and thinking-depth calibration, tool use triggering, literal instruction following, subagent control, and design and frontend defaults. |
| [Prompting Claude Haiku 5.5](https://platform.claude.com/docs/en/build-with-claude/prompt-engineering/prompting-claude-haiku-5-5) | Differences from Claude Haiku 4.5: effort levels, search, JSON output with your own tools, early stopping in long agent prompts, verification on coding tasks, mid-turn user messages, system prompt adherence in chatbots, and safeguard refusals. |

## General principles

The techniques in this section and the sections that follow apply to current Claude models, except where a technique names a model. Treat a technique that names a model as measured on that model. Before you apply it to another model, test it against [your own evaluations](https://platform.claude.com/docs/en/test-and-evaluate/develop-tests).

### Be clear and direct

Claude responds well to clear, explicit instructions. Being specific about the output you want can help enhance results. If you want Claude to do more than the task strictly requires, explicitly request it rather than relying on the model to infer this from vague prompts.

Think of Claude as a brilliant but new employee who lacks context on your norms and workflows. The more precisely you explain what you want, the better the result.

**Key test:** Show your prompt to a colleague with minimal context on the task and ask them to follow it. If they’d be confused, Claude will be too.

* Be specific about the output format and constraints you want.
* Provide instructions as sequential steps using numbered lists or bullet points when the order or completeness of steps matters.

<Accordion title="Example: Creating an analytics dashboard" defaultOpen>
  **Less effective:**

  ```text wrap
  Create an analytics dashboard
  ```

  **More effective:**

  ```text wrap
  Create an analytics dashboard. Include as many relevant features and interactions as possible. Go beyond the basics to create a fully-featured implementation.
  ```
</Accordion>

### Add context to improve performance

Providing context or motivation behind your instructions, such as explaining to Claude why such behavior is important, can give Claude more information about your goals and help it deliver more targeted responses.

<Accordion title="Example: Formatting preferences" defaultOpen>
  **Less effective:**

  ```text wrap
  NEVER use ellipses
  ```

  **More effective:**

  ```text wrap
  Your response will be read aloud by a text-to-speech engine, so never use ellipses since the text-to-speech engine will not know how to pronounce them.
  ```
</Accordion>

Claude can generalize from the explanation.

### Use examples effectively

Examples are one of the most reliable ways to steer Claude’s output format, tone, and structure. A few well-crafted examples (known as few-shot or multishot prompting) improve accuracy and consistency.

When adding examples, make them:

* **Relevant:** Mirror your actual use case closely.
* **Diverse:** Cover edge cases and vary enough that Claude doesn’t pick up unintended patterns.
* **Structured:** Wrap examples in `<example>` tags (multiple examples in `<examples>` tags) so Claude can distinguish them from instructions.

<Tip>
  Include 3–5 examples for best results. You can also ask Claude to evaluate your examples for relevance and diversity, or to generate additional ones based on your initial set.
</Tip>

### Structure prompts with XML tags

XML tags help Claude parse complex prompts unambiguously, especially when your prompt mixes instructions, context, examples, and variable inputs. Wrapping each type of content in its own tag (for example, `<instructions>`, `<context>`, `<input>`) reduces misinterpretation.

Best practices:

* Use consistent, descriptive tag names across your prompts.
* Nest tags when content has a natural hierarchy (documents inside `<documents>`, each inside `<document index="n">`).

### Give Claude a role

Setting a role in the system prompt focuses Claude’s behavior and tone for your use case. Even a single sentence makes a difference:

<CodeGroup>
  ```bash cURL
  curl https://api.anthropic.com/v1/messages \
    -H "content-type: application/json" \
    -H "x-api-key: $ANTHROPIC_API_KEY" \
    -H "anthropic-version: 2026-10-21" \
    -d '{
      "model": "claude-opus-5-6",
      "max_tokens": 1024,
      "system": "You are a helpful coding assistant specializing in Python.",
      "messages": [
        {"role": "user", "content": "How do I sort a list of dictionaries by key?"}
      ]
    }'
  ```

  ```bash CLI
  ant messages create \
    --model claude-opus-5-6 \
    --max-tokens 1024 \
    --system "You are a helpful coding assistant specializing in Python." \
    --message '{role: user, content: "How do I sort a list of dictionaries by key?"}'
  ```

  ```python Python
  client = anthropic.Anthropic()

  message = client.messages.create(
      model="claude-opus-5-6",
      max_tokens=1024,
      system="You are a helpful coding assistant specializing in Python.",
      messages=[
          {"role": "user", "content": "How do I sort a list of dictionaries by key?"}
      ],
  )

  print(message.content)
  ```

  ```typescript TypeScript
  const client = new Anthropic();

  const message = await client.messages.create({
    model: "claude-opus-5-6",
    max_tokens: 1024,
    system: "You are a helpful coding assistant specializing in Python.",
    messages: [{ role: "user", content: "How do I sort a list of dictionaries by key?" }]
  });

  console.log(message.content);
  ```

  ```csharp C#
  AnthropicClient client = new();

  var parameters = new MessageCreateParams
  {
      Model = Model.ClaudeOpus5_6,
      MaxTokens = 1024,
      System = "You are a helpful coding assistant specializing in Python.",
      Messages = [new UserMessageParam { Content = "How do I sort a list of dictionaries by key?" }]
  };

  var message = await client.Messages.Create(parameters);
  Console.WriteLine(message);
  ```

  ```go Go
  client := anthropic.NewClient()

  message, err := client.Messages.New(context.TODO(), anthropic.MessageNewParams{
  	Model:     anthropic.ModelClaudeOpus5_6,
  	MaxTokens: 1024,
  	System: []anthropic.TextBlockParam{
  		{Text: "You are a helpful coding assistant specializing in Python."},
  	},
  	Messages: []anthropic.MessageParam{
  		anthropic.NewUserMessage(anthropic.NewTextBlock("How do I sort a list of dictionaries by key?")),
  	},
  })
  if err != nil {
  	log.Fatal(err)
  }
  fmt.Println(message.Content)
  ```

  ```java Java
  AnthropicClient client = AnthropicOkHttpClient.fromEnv();

  MessageCreateParams params = MessageCreateParams.builder()
      .model(Model.CLAUDE_OPUS_5_6)
      .maxTokens(1024)
      .system("You are a helpful coding assistant specializing in Python.")
      .addUserMessage("How do I sort a list of dictionaries by key?")
      .build();

  Message message = client.messages().create(params);
  System.out.println(message.content());
  ```

  ```php PHP
  $client = new Client();

  $message = $client->messages->create(
      maxTokens: 1024,
      messages: [
          ['role' => 'user', 'content' => 'How do I sort a list of dictionaries by key?']
      ],
      model: Model::CLAUDE_OPUS_5_6,
      system: 'You are a helpful coding assistant specializing in Python.',
  );

  echo json_encode($message->content, JSON_PRETTY_PRINT), PHP_EOL;
  ```

  ```ruby Ruby
  client = Anthropic::Client.new

  message = client.messages.create(
    model: Anthropic::Model::CLAUDE_OPUS_5_6,
    max_tokens: 1024,
    system: "You are a helpful coding assistant specializing in Python.",
    messages: [
      { role: "user", content: "How do I sort a list of dictionaries by key?" }
    ]
  )

  puts message.content
  ```

  ```rust Rust
  let client = Client::from_env()?;

  let question = MessageParam::user("How do I sort a list of dictionaries by key?");
  let params = MessageCreateParams::builder()
      .model(Model::ClaudeOpus5_6)
      .max_tokens(1024)
      .messages([question])
      .system("You are a helpful coding assistant specializing in Python.")
      .build();
  let message = client.messages().create(params).await?;

  println!("{:#?}", message.content);
  ```
</CodeGroup>

### Long context prompting

When working with large documents or data-rich inputs (20k+ tokens), structure your prompt carefully to get the best results:

* **Put long-form data at the top:** Place your long documents and inputs near the top of your prompt, above your query, instructions, and examples. This improves performance across all models.

  <Note>
    Queries at the end can improve response quality by up to 30 percent in tests, especially with complex, multidocument inputs.
  </Note>

* **Structure document content and metadata with XML tags:** When using multiple documents, wrap each document in `<document>` tags with `<document_content>` and `<source>` (and other metadata) subtags for clarity.

  <Accordion title="Example multidocument structure">
    ```xml
    <documents>
      <document index="1">
        <source>annual_report_2023.pdf</source>
        <document_content>
          {{ANNUAL_REPORT}}
        </document_content>
      </document>
      <document index="2">
        <source>competitor_analysis_q2.xlsx</source>
        <document_content>
          {{COMPETITOR_ANALYSIS}}
        </document_content>
      </document>
    </documents>

    Analyze the annual report and competitor analysis. Identify strategic advantages and recommend Q3 focus areas.
    ```
  </Accordion>

* **Ground responses in quotes:** For long document tasks, ask Claude to quote relevant parts of the documents first before carrying out its task. This helps Claude focus on the relevant content and ignore the rest of the document.

  <Accordion title="Example quote extraction">
    ```xml
    You are an AI physician's assistant. Your task is to help doctors diagnose possible patient illnesses.

    <documents>
      <document index="1">
        <source>patient_symptoms.txt</source>
        <document_content>
          {{PATIENT_SYMPTOMS}}
        </document_content>
      </document>
      <document index="2">
        <source>patient_records.txt</source>
        <document_content>
          {{PATIENT_RECORDS}}
        </document_content>
      </document>
      <document index="3">
        <source>patient01_appt_history.txt</source>
        <document_content>
          {{PATIENT01_APPOINTMENT_HISTORY}}
        </document_content>
      </document>
    </documents>

    Find quotes from the patient records and appointment history that are relevant to diagnosing the patient's reported symptoms. Place these in <quotes> tags. Then, based on these quotes, list all information that would help the doctor diagnose the patient's symptoms. Place your diagnostic information in <info> tags.
    ```
  </Accordion>

### Model self-knowledge

To have Claude identify itself correctly in your application, use this prompt with your model’s name:

```text Sample prompt for model identity wrap
The assistant is Claude, created by Anthropic. The current model is Claude Opus 5.6.
```

For LLM-powered apps that need to specify a model string, use this prompt with your model’s name and [model ID](https://platform.claude.com/docs/en/models/overview):

```text Sample prompt for model string wrap
When an LLM is needed, please default to Claude Opus 5.6 unless the user requests
otherwise. The exact model string for Claude Opus 5.6 is claude-opus-5-6.
```

## Output and formatting

### Communication style and verbosity

Claude’s latest models have a more concise and natural communication style compared to previous models:

* **More direct and grounded:** Provides fact-based progress reports rather than self-celebratory updates
* **More conversational:** Slightly more fluent and colloquial, less machine-like
* **Less verbose:** Might skip detailed summaries for efficiency unless prompted otherwise

This means Claude might skip verbal summaries after tool calls, jumping directly to the next action. If you prefer more visibility into its work:

```text Sample prompt wrap
After completing a task that involves tool use, provide a quick summary of the work you've done.
```

Some models differ from these defaults. Check your model’s guide in the [Model-specific guidance](https://platform.claude.com/docs/en/build-with-claude/prompt-engineering/claude-prompting-best-practices#model-specific-guidance) section. For example:

* **Claude Opus 5:** Its default user-facing responses can run long, and lowering the [effort setting](https://platform.claude.com/docs/en/build-with-claude/effort) doesn’t reliably shorten them. Prompt explicitly for conciseness. For a sample instruction, see the [Response length and verbosity](https://platform.claude.com/docs/en/build-with-claude/prompt-engineering/prompting-claude-opus-5#response-length-and-verbosity) section of the Claude Opus 5 guide.
* **Claude Fable 5.1:** It tends to write few progress updates during long tool-calling turns. Remove any instruction that holds updates back, then ask for them explicitly. See the [Ask for user-facing progress updates](https://platform.claude.com/docs/en/build-with-claude/prompt-engineering/prompting-claude-fable-5-1#ask-for-user-facing-progress-updates) section of the Claude Fable 5.1 guide.
* **Claude Fable 5.2:** It sometimes writes few progress updates during long runs of tool calls. It might also make its first tool call without saying what it’s about to do. Ask for an opening line and for regular updates. See the [Keep users informed during long turns](https://platform.claude.com/docs/en/build-with-claude/prompt-engineering/prompting-claude-fable-5-2#keep-users-informed-during-long-turns) section of the Claude Fable 5.2 guide.

### Control the format of responses

There are a few particularly effective ways to steer output formatting:

1. **Tell Claude what to do instead of what not to do**

   * Instead of: “Do not use markdown in your response”
   * Try: “Your response should be composed of smoothly flowing prose paragraphs.”

2. **Use XML format indicators**

   * Try: “Write the prose sections of your response in \<smoothly\_flowing\_prose\_paragraphs> tags.”

3. **Match your prompt style to the output you want**

   Your prompt’s formatting might influence Claude’s. For example, removing Markdown from your prompt can reduce the Markdown in the output.

4. **Use detailed prompts for specific formatting preferences**

   For more control over Markdown and other formatting, give explicit guidance:

````text Sample prompt to minimize markdown wrap
<avoid_excessive_markdown_and_bullet_points>
When writing reports, documents, technical explanations, analyses, or any long-form
content, write in clear, flowing prose using complete paragraphs and sentences. Use
standard paragraph breaks for organization and reserve markdown primarily for `inline
code`, code blocks (```...```), and simple headings (## and ###). Avoid using **bold**
and *italics*.

DO NOT use ordered lists (1. ...) or unordered lists (*) unless: a) you're presenting
truly discrete items where a list format is the best option, or b) the user explicitly
requests a list or ranking

Instead of listing items with bullets or numbers, incorporate them naturally into
sentences. This guidance applies especially to technical writing. Using prose instead of
excessive formatting will improve user satisfaction. NEVER output a series of overly
short bullet points.

Your goal is readable, flowing text that guides the reader naturally through ideas
rather than fragmenting information into isolated points.
</avoid_excessive_markdown_and_bullet_points>
````

Depending on the model, a prompt this strict can suppress structure that the content needs. Claude Fable 5.1 already formats sparingly, so on that model, remove the prompt or use a [shorter formatting rule](https://platform.claude.com/docs/en/build-with-claude/prompt-engineering/prompting-claude-fable-5-1#formatting-in-chat). Claude Sonnet 5.6 [follows formatting instructions very closely](https://platform.claude.com/docs/en/build-with-claude/prompt-engineering/prompting-claude-sonnet-5-6#formatting-instructions), so if you want lists, remove the rules against them.

### LaTeX output

Claude’s latest models default to LaTeX for mathematical expressions, equations, and technical explanations. If you prefer plain text, add the following instructions to your prompt:

```text Sample prompt wrap
Format your response in plain text only. Do not use LaTeX, MathJax, or any markup
notation such as \( \), $, or \frac{}{}. Write all math expressions using standard text
characters (e.g., "/" for division, "*" for multiplication, and "^" for exponents).
```

### Document creation

Claude’s latest models create presentations, animations, and visual documents with strong instruction following, and usually produce usable output on the first try.

For best results with document creation:

```text Sample prompt wrap
Create a professional presentation on [topic]. Include thoughtful design elements,
visual hierarchy, and engaging animations where appropriate.
```

### Migrating away from prefilled responses

Starting with Claude 4.6 models and [Claude Mythos Preview](https://anthropic.com/glasswing), prefilled responses (providing a partial assistant message for Claude to continue from) on the last assistant turn are no longer supported. Requests with prefilled assistant messages to these models return a 400 error. Model intelligence and instruction following have advanced such that most use cases of prefill no longer require it. Earlier models continue to support prefills, and adding assistant messages elsewhere in the conversation is not affected.

Here are common prefill scenarios and how to migrate away from them:

<Accordion title="Controlling output formatting">
  Prefills have been used to force specific output formats such as JSON/YAML, classification, and similar patterns where the prefill constrains Claude to a particular structure.

  **Migration:** The [structured outputs](https://platform.claude.com/docs/en/build-with-claude/structured-outputs) feature is designed specifically to make Claude’s responses follow a given schema. Try asking the model to conform to your output structure first, as newer models can reliably match complex schemas when told to, especially if implemented with retries. For classification tasks, use either tools with an enum field containing your valid labels or structured outputs.
</Accordion>

<Accordion title="Eliminating preambles">
  Prefills such as `Here is the requested summary:\n` were used to skip introductory text.

  **Migration:** Use direct instructions in the system prompt: “Respond directly without preamble. Do not start with phrases like ‘Here is...’, ‘Based on...’, etc.” Alternatively, direct the model to output within XML tags, use structured outputs, or use tool calling. If the occasional preamble slips through, strip it in post-processing.
</Accordion>

<Accordion title="Avoiding bad refusals">
  Prefills were used to steer around unnecessary refusals.

  **Migration:** Claude is much better at appropriate refusals now. Clear prompting within the `user` message without prefill should be sufficient.
</Accordion>

<Accordion title="Continuations">
  Prefills were used to continue partial completions, resume interrupted responses, or extend a previous generation from where it ended.

  **Migration:** Move the continuation to the user message, and include the final text from the interrupted response: “Your previous response was interrupted and ended with \`\[previous\_response]\`. Continue from where you left off.” If this is part of error-handling or incomplete-response-handling and there is no UX penalty, retry the request.
</Accordion>

<Accordion title="Context hydration and role consistency">
  Prefills were used to periodically ensure refreshed or injected context.

  **Migration:** For very long conversations, inject what were previously prefilled-assistant reminders into the user turn. If context hydration is part of a more complex agentic system, consider hydrating through tools (expose or encourage use of tools containing context based on heuristics such as number of turns) or during [context compaction](https://platform.claude.com/docs/en/build-with-claude/compaction).
</Accordion>

## Tool use

### Tool usage

Claude’s latest models are trained for precise instruction following and benefit from explicit direction to use specific tools. If you say “can you suggest some changes,” Claude will sometimes provide suggestions rather than implementing them, even if making changes might be what you intended. To learn how to define tools and troubleshoot tool triggering, see [Tool use with Claude](https://platform.claude.com/docs/en/agents-and-tools/tool-use/overview).

For Claude to take action, be more explicit:

<Accordion title="Example: Explicit instructions" defaultOpen>
  **Less effective (Claude will only suggest):**

  ```text wrap
  Can you suggest some changes to improve this function?
  ```

  **More effective (Claude will make the changes):**

  ```text wrap
  Change this function to improve its performance.
  ```

  Or:

  ```text wrap
  Make these edits to the authentication flow.
  ```
</Accordion>

To make Claude more proactive about taking action by default, you can add this to your system prompt:

```text Sample prompt for proactive action wrap
<default_to_action>
By default, implement changes rather than only suggesting them. If the user's intent is
unclear, infer the most useful likely action and proceed, using tools to discover any
missing details instead of guessing. Try to infer the user's intent about whether a tool
call (e.g., file edit or read) is intended or not, and act accordingly.
</default_to_action>
```

On the other hand, if you want the model to be more hesitant by default, less prone to starting implementations immediately, and only take action if requested, you can steer this behavior with a prompt such as the following:

```text Sample prompt for conservative action wrap
<do_not_act_before_instructions>
Do not jump into implementation or change files unless clearly instructed to make
changes. When the user's intent is ambiguous, default to providing information, doing
research, and providing recommendations rather than taking action. Only proceed with
edits, modifications, or implementations when the user explicitly requests them.
</do_not_act_before_instructions>
```

Claude Opus 4.5 and Claude Opus 4.6 are also more responsive to the system prompt than previous models. If your prompts were designed to reduce undertriggering on tools or skills, these models might now overtrigger. The fix is to soften any aggressive language. Where you might have said “CRITICAL: You MUST use this tool when...,” you can use more normal prompting such as “Use this tool when...” instead.

### Optimize parallel tool calling

Claude’s latest models run independent tool calls in parallel. These models:

* Run multiple speculative searches during research
* Read several files at once to build context faster
* Run bash commands in parallel (which can even bottleneck system performance)

This behavior is steerable. Although the model has a high success rate in parallel tool calling without prompting, you can boost this to about 100 percent or adjust the aggression level:

```text Sample prompt for maximum parallel efficiency wrap
<use_parallel_tool_calls>
If you intend to call multiple tools and there are no dependencies between the tool
calls, make all of the independent tool calls in parallel. Prioritize calling tools
simultaneously whenever the actions can be done in parallel rather than sequentially.
For example, when reading 3 files, run 3 tool calls in parallel to read all 3 files into
context at the same time. Maximize use of parallel tool calls where possible to increase
speed and efficiency. However, if some tool calls depend on previous calls to inform
dependent values like the parameters, do NOT call these tools in parallel and instead
call them sequentially. Never use placeholders or guess missing parameters in tool
calls.
</use_parallel_tool_calls>
```

```text Sample prompt to reduce parallel execution wrap
Execute operations sequentially with brief pauses between each step to ensure stability.
```

On Claude Fable 5.1 in long agent loops, send the parallel-calls instruction as a turn-scoped system message after each round of tool results. See [Batch independent tool calls in agent loops](https://platform.claude.com/docs/en/build-with-claude/prompt-engineering/prompting-claude-fable-5-1#batch-independent-tool-calls-in-agent-loops).

## Thinking and reasoning

### Overthinking and excessive thoroughness

Claude Opus 4.6 does more upfront exploration than previous models, especially at higher [`effort`](https://platform.claude.com/docs/en/build-with-claude/effort) settings. This initial work often helps to optimize the final results, but the model might gather extensive context or pursue multiple threads of research without being prompted. If your prompts previously encouraged the model to be more thorough, you should tune that guidance for Claude Opus 4.6:

* **Replace blanket defaults with more targeted instructions.** Instead of “Default to using \[tool],” add guidance such as “Use \[tool] when it would enhance your understanding of the problem.”
* **Remove over-prompting.** Tools that undertriggered in previous models are likely to trigger appropriately now. Instructions such as “If in doubt, use \[tool]” cause overtriggering.
* **Use effort as a fallback.** If Claude continues to be overly aggressive, use a lower setting for `effort`.

In some cases, Claude Opus 4.6 might think extensively, which can inflate thinking tokens and slow down responses. If this behavior is undesirable, you can add explicit instructions to constrain its reasoning, or you can lower the `effort` setting to reduce overall thinking and token usage.

```text Sample prompt wrap
When you're deciding how to approach a problem, choose an approach and commit to it.
Avoid revisiting decisions unless you encounter new information that directly
contradicts your reasoning. If you're weighing two approaches, pick one and see it
through. You can always course-correct later if the chosen approach fails.
```

The `effort` parameter guides thinking depth, but it doesn’t guarantee a token count. For a hard ceiling on thinking costs, set `max_tokens`, which caps a request’s total output, thinking and response text combined. Set it high enough to leave room for both. At the cap, the response stops with `stop_reason: "max_tokens"`. See [Controlling spend](https://platform.claude.com/docs/en/build-with-claude/thinking/pricing#controlling-spend) in Thinking pricing.

### Leverage thinking and interleaved thinking capabilities

Thinking is especially helpful for complex multistep reasoning and for reflection after tool use. Claude 4.6 and later models and Claude Mythos Preview support [adaptive thinking](https://platform.claude.com/docs/en/build-with-claude/thinking) (`thinking: {type: "adaptive"}`), where Claude determines when and how much to think. Use it for agentic work, such as multistep tool use, complex coding, and long-horizon agent loops.

If you omit the `thinking` (csharp, go: `Thinking`) parameter, the result depends on the model:

* **Claude 5 and later models and Claude Mythos Preview:** Thinking is on, so a response can start with `thinking` blocks. Select content blocks by `type` rather than by position, and leave room in `max_tokens` (java, php: `maxTokens`; csharp, go: `MaxTokens`) for thinking.
* **Other models:** Thinking is off.

To check whether you can turn thinking off on your model, and at which effort levels, see [Thinking types by model](https://platform.claude.com/docs/en/build-with-claude/thinking/reference/configuration#thinking-types-by-model).

#### Guide Claude’s thinking

[Adaptive thinking](https://platform.claude.com/docs/en/build-with-claude/thinking) is the feature that lets Claude determine how much reasoning each request needs. When it’s on, Claude reasons more at higher [effort](https://platform.claude.com/docs/en/build-with-claude/effort) levels and on more complex queries. It can answer an easier query directly, but how often it does varies by model. For example, at `high` effort and above, Claude Fable 5.2 and Claude Mythos 5.2 think before almost every reply.

Your prompt can also [steer Claude’s thinking](https://platform.claude.com/docs/en/build-with-claude/thinking/adaptive), both before it responds and between tool calls (interleaved thinking). For example, ask it to reflect on tool results:

```text Example prompt wrap
After receiving tool results, carefully reflect on their quality and determine optimal
next steps before proceeding. Use your thinking to plan and iterate based on this new
information, and then take the best next action.
```

If Claude thinks more often than you want, which can happen with a large or complex system prompt, tell it when to think:

```text Sample prompt wrap
Thinking adds latency and should only be used when it will meaningfully improve
answer quality - typically for problems that require multistep reasoning. When in
doubt, respond directly.
```

Depending on the model, effort can be the better control. On Claude Fable 5.2, [lower the effort level](https://platform.claude.com/docs/en/build-with-claude/prompt-engineering/prompting-claude-fable-5-2#calibrate-effort) instead of adding this prompt. In Anthropic’s testing, an instruction to answer directly without deliberating didn’t stop that model from thinking at `medium` effort and above. On Claude Sonnet 5.6, try `low` effort first. To reduce thinking further, add the [prompt tested on that model](https://platform.claude.com/docs/en/build-with-claude/prompt-engineering/prompting-claude-sonnet-5-6#reduce-thinking).

#### Prompt for better reasoning

To improve how Claude works through a problem, try these techniques:

* **Prefer general instructions over prescriptive steps.** A prompt such as “think thoroughly” often produces better reasoning than a hand-written step-by-step plan. Claude’s reasoning frequently exceeds what a human would prescribe.
* **Show worked examples.** Multishot examples in your prompt shape how Claude approaches similar problems in its own thinking blocks. Present each example as a problem, the method to apply, and the expected answer.
* **Ask Claude to self-check.** Append an instruction such as “Before you finish, verify your answer against \[test criteria].” This catches errors reliably, especially for coding and math. On Claude Opus 5, remove such instructions. That model verifies its work well without them, and they can cause [over-verification](https://platform.claude.com/docs/en/build-with-claude/prompt-engineering/prompting-claude-opus-5#task-scope-and-over-verification), which adds tokens and latency.

When thinking is off, you can fall back on chain-of-thought (CoT) prompting. Ask Claude to think through the problem first and to put its final answer in `<answer>` tags so you can extract it. Some models need a different approach:

* **[Models with safety classifiers](https://platform.claude.com/docs/en/build-with-claude/refusals-and-fallback#feature-availability):** Use adaptive thinking instead, with a lower effort level if cost or latency matters. These models might [decline a prompt that asks them to write their reasoning](https://platform.claude.com/docs/en/build-with-claude/refusals-and-fallback/reference/categories#reasoning-extraction), for example in `<thinking>` tags.
* **Claude Opus 4.5:** With thinking off, this model is particularly sensitive to the word “think” and its variants. Try an alternative such as “consider,” “evaluate,” or “reason through.”

#### Move from extended thinking to adaptive thinking

With [extended thinking](https://platform.claude.com/docs/en/build-with-claude/extended-thinking), you set a thinking budget yourself (`thinking: {type: "enabled", budget_tokens: N}`). In Anthropic’s evaluations, adaptive thinking reliably performs better. Your next step depends on the model:

* **Claude 4.7 and later models:** Move to adaptive thinking. The API returns a 400 error for `budget_tokens` (java, php: `budgetTokens`; csharp, go: `BudgetTokens`).
* **Claude Opus 4.6, Claude Sonnet 4.6, and Claude Mythos Preview:** Consider moving. The API accepts extended thinking, but it’s deprecated on the Claude 4.6 models.
* **Claude 4.5 and earlier models:** [Migrate to a more recent model](https://platform.claude.com/docs/en/about-claude/models/migration-guide) to get adaptive thinking. Until you do, keep extended thinking, which is the only kind that these models support.

To move a request to adaptive thinking, follow these steps:

1. Set `thinking` (csharp, go: `Thinking`) to `{type: "adaptive"}` with no `budget_tokens` (java, php: `budgetTokens`; csharp, go: `BudgetTokens`). On [models where thinking is always on or on by default](https://platform.claude.com/docs/en/build-with-claude/thinking/reference/configuration#thinking-types-by-model), you can omit the field instead.
2. Set `output_config.effort` (java, php: `outputConfig.effort`; csharp, go: `OutputConfig.Effort`) to control thinking depth. Don’t convert your budget into a level. Start from the [recommended effort levels](https://platform.claude.com/docs/en/build-with-claude/effort#recommended-effort-levels), and compare levels on your own evaluations.
3. Leave room in `max_tokens` (java, php: `maxTokens`; csharp, go: `MaxTokens`) for thinking and the response text. If a response ends with `stop_reason: "max_tokens"`, raise the limit or lower the effort level.

Before the move, this request sets a thinking budget on Claude Opus 4.6:

<CodeGroup>
  ```bash cURL
  # Before: extended thinking with a manual budget
  curl https://api.anthropic.com/v1/messages \
    -H "content-type: application/json" \
    -H "x-api-key: $ANTHROPIC_API_KEY" \
    -H "anthropic-version: 2026-10-21" \
    -d '{
      "model": "claude-opus-4-6",
      "max_tokens": 16000,
      "thinking": {"type": "enabled", "budget_tokens": 10000},
      "messages": [
        {"role": "user", "content": "..."}
      ]
    }'
  ```

  ```bash CLI
  # Before: extended thinking with a manual budget
  ant messages create <<'YAML'
  model: claude-opus-4-6
  max_tokens: 16000
  thinking:
    type: enabled
    budget_tokens: 10000
  messages:
    - role: user
      content: "..."
  YAML
  ```

  ```python Python
  client = anthropic.Anthropic()

  # Before: extended thinking with a manual budget
  client.messages.create(
      model="claude-opus-4-6",
      max_tokens=16000,
      thinking={"type": "enabled", "budget_tokens": 10000},
      messages=[{"role": "user", "content": "..."}],
  )
  ```

  ```typescript TypeScript
  const client = new Anthropic();

  // Before: extended thinking with a manual budget
  await client.messages.create({
    model: "claude-opus-4-6",
    max_tokens: 16000,
    thinking: { type: "enabled", budget_tokens: 10000 },
    messages: [{ role: "user", content: "..." }]
  });
  ```

  ```csharp C#
  AnthropicClient client = new();

  // Before: extended thinking with a manual budget
  await client.Messages.Create(new MessageCreateParams
  {
      Model = Model.ClaudeOpus4_6,
      MaxTokens = 16000,
      Thinking = new ThinkingConfigEnabled(budgetTokens: 10000),
      Messages = [new UserMessageParam { Content = "..." }]
  });
  ```

  ```go Go
  client := anthropic.NewClient()

  // Before: extended thinking with a manual budget
  _, err := client.Messages.New(context.TODO(), anthropic.MessageNewParams{
  	Model:     anthropic.ModelClaudeOpus4_6,
  	MaxTokens: 16000,
  	Thinking: anthropic.ThinkingConfigParamUnion{
  		OfEnabled: &anthropic.ThinkingConfigEnabledParam{BudgetTokens: 10000},
  	},
  	Messages: []anthropic.MessageParam{
  		anthropic.NewUserMessage(anthropic.NewTextBlock("...")),
  	},
  })
  if err != nil {
  	log.Fatal(err)
  }
  ```

  ```java Java
  AnthropicClient client = AnthropicOkHttpClient.fromEnv();

  // Before: extended thinking with a manual budget
  client.messages().create(MessageCreateParams.builder()
      .model(Model.CLAUDE_OPUS_4_6)
      .maxTokens(16000L)
      .thinking(ThinkingConfigEnabled.builder()
          .budgetTokens(10000L)
          .build())
      .addUserMessage("...")
      .build());
  ```

  ```php PHP
  $client = new Client();

  // Before: extended thinking with a manual budget
  $client->messages->create(
      model: Model::CLAUDE_OPUS_4_6,
      maxTokens: 16000,
      thinking: ['type' => 'enabled', 'budgetTokens' => 10000],
      messages: [['role' => 'user', 'content' => '...']],
  );
  ```

  ```ruby Ruby
  client = Anthropic::Client.new

  # Before: extended thinking with a manual budget
  client.messages.create(
    model: Anthropic::Model::CLAUDE_OPUS_4_6,
    max_tokens: 16000,
    thinking: { type: "enabled", budget_tokens: 10000 },
    messages: [{ role: "user", content: "..." }]
  )
  ```

  ```rust Rust
  let client = Client::from_env()?;

  // Before: extended thinking with a manual budget
  let question = MessageParam::user("...");
  let params = MessageCreateParams::builder()
      .model(Model::ClaudeOpus4_6)
      .max_tokens(16_000)
      .messages([question])
      .thinking(ThinkingConfigEnabled::new(10_000)) // budget_tokens
      .build();
  client.messages().create(params).await?;
  ```
</CodeGroup>

After the move, the request uses adaptive thinking, with `high` effort as an example. It also switches to the latest Opus model:

<CodeGroup>
  ```bash cURL
  # After: adaptive thinking with effort
  curl https://api.anthropic.com/v1/messages \
    -H "content-type: application/json" \
    -H "x-api-key: $ANTHROPIC_API_KEY" \
    -H "anthropic-version: 2026-10-21" \
    -d '{
      "model": "claude-opus-5-6",
      "max_tokens": 16000,
      "thinking": {"type": "adaptive"},
      "output_config": {"effort": "high"},
      "messages": [
        {"role": "user", "content": "..."}
      ]
    }'
  ```

  ```bash CLI
  # After: adaptive thinking with effort
  ant messages create <<'YAML'
  model: claude-opus-5-6
  max_tokens: 16000
  thinking:
    type: adaptive
  output_config:
    effort: high
  messages:
    - role: user
      content: "..."
  YAML
  ```

  ```python Python
  client = anthropic.Anthropic()

  # After: adaptive thinking with effort
  client.messages.create(
      model="claude-opus-5-6",
      max_tokens=16000,
      thinking={"type": "adaptive"},
      output_config={"effort": "high"},
      messages=[{"role": "user", "content": "..."}],
  )
  ```

  ```typescript TypeScript
  const client = new Anthropic();

  // After: adaptive thinking with effort
  await client.messages.create({
    model: "claude-opus-5-6",
    max_tokens: 16000,
    thinking: { type: "adaptive" },
    output_config: { effort: "high" },
    messages: [{ role: "user", content: "..." }]
  });
  ```

  ```csharp C#
  AnthropicClient client = new();

  // After: adaptive thinking with effort
  await client.Messages.Create(new MessageCreateParams
  {
      Model = Model.ClaudeOpus5_6,
      MaxTokens = 16000,
      Thinking = new ThinkingConfigAdaptive(),
      OutputConfig = new OutputConfig { Effort = Effort.High },
      Messages = [new UserMessageParam { Content = "..." }]
  });
  ```

  ```go Go
  client := anthropic.NewClient()

  // After: adaptive thinking with effort
  _, err := client.Messages.New(context.TODO(), anthropic.MessageNewParams{
  	Model:     anthropic.ModelClaudeOpus5_6,
  	MaxTokens: 16000,
  	Thinking: anthropic.ThinkingConfigParamUnion{
  		OfAdaptive: &anthropic.ThinkingConfigAdaptiveParam{},
  	},
  	OutputConfig: anthropic.OutputConfigParam{
  		Effort: anthropic.OutputConfigEffortHigh,
  	},
  	Messages: []anthropic.MessageParam{
  		anthropic.NewUserMessage(anthropic.NewTextBlock("...")),
  	},
  })
  if err != nil {
  	log.Fatal(err)
  }
  ```

  ```java Java
  AnthropicClient client = AnthropicOkHttpClient.fromEnv();

  // After: adaptive thinking with effort
  client.messages().create(MessageCreateParams.builder()
      .model(Model.CLAUDE_OPUS_5_6)
      .maxTokens(16000L)
      .thinking(ThinkingConfigAdaptive.builder().build())
      .outputConfig(OutputConfig.builder()
          .effort(OutputConfig.Effort.HIGH)
          .build())
      .addUserMessage("...")
      .build());
  ```

  ```php PHP
  $client = new Client();

  // After: adaptive thinking with effort
  $client->messages->create(
      model: Model::CLAUDE_OPUS_5_6,
      maxTokens: 16000,
      thinking: ['type' => 'adaptive'],
      outputConfig: ['effort' => 'high'],
      messages: [['role' => 'user', 'content' => '...']],
  );
  ```

  ```ruby Ruby
  client = Anthropic::Client.new

  # After: adaptive thinking with effort
  client.messages.create(
    model: Anthropic::Model::CLAUDE_OPUS_5_6,
    max_tokens: 16000,
    thinking: { type: "adaptive" },
    output_config: { effort: "high" },
    messages: [{ role: "user", content: "..." }]
  )
  ```

  ```rust Rust
  let client = Client::from_env()?;

  // After: adaptive thinking with effort
  let question = MessageParam::user("...");
  let params = MessageCreateParams::builder()
      .model(Model::ClaudeOpus5_6)
      .max_tokens(16_000)
      .messages([question])
      .thinking(ThinkingConfigAdaptive::new())
      .output_config(OutputConfig::new().effort(EffortLevel::High))
      .build();
  client.messages().create(params).await?;
  ```
</CodeGroup>

## Agentic systems

### Long-horizon reasoning and state tracking

Claude’s latest models handle long-horizon reasoning tasks with strong state tracking. Claude maintains orientation across extended sessions by focusing on incremental progress, making steady advances on a few things at a time rather than attempting everything at once. This capability especially emerges over multiple context windows or task iterations, where Claude can work on a complex task, save the state, and continue with a fresh context window.

#### Context awareness and multiwindow workflows

Only Claude Sonnet 4.5 and Claude Haiku 4.5 have [context awareness](https://platform.claude.com/docs/en/build-with-claude/context-windows#context-awareness). These models track their remaining context window (their “token budget”) throughout a conversation and manage tasks against the space that remains.

Claude Sonnet 4.5 is retired on [Anthropic-operated platforms](https://platform.claude.com/docs/en/about-claude/model-deprecations#overview). For its retirement date and recommended replacement, see [Model deprecations](https://platform.claude.com/docs/en/about-claude/model-deprecations#2026-09-30-claude-sonnet-4-5-model). [Partner-operated platforms](https://platform.claude.com/docs/en/about-claude/model-deprecations#overview) set their own retirement schedules.

**Managing context limits:**

If you are using Claude in an agent harness that compacts context or allows saving context to external files (as in Claude Code), consider adding this information to your prompt so Claude can behave accordingly. Otherwise, Claude might sometimes naturally attempt to bring its work to a close as it approaches the context limit. The following is an example prompt:

```text Sample prompt wrap
Your context window will be automatically compacted as it approaches its limit, allowing
you to continue working indefinitely from where you left off. Therefore, do not stop
tasks early due to token budget concerns. As you approach your token budget limit, save
your current progress and state to memory before the context window refreshes. Always be
as persistent and autonomous as possible and complete tasks fully, even if the end of
your budget is approaching. Never artificially stop any task early regardless of the
context remaining.
```

The [memory tool](https://platform.claude.com/docs/en/agents-and-tools/tool-use/memory-tool) pairs well with context awareness for managing context transitions.

#### Workflows across multiple context windows

For tasks spanning multiple context windows:

1. **Use a different prompt for the very first context window:** Use the first context window to set up a framework (write tests, create setup scripts), then use future context windows to iterate on a todo-list.

2. **Have the model write tests in a structured format:** Ask Claude to create tests before starting work and keep track of them in a structured format (for example, `tests.json`). This leads to better long-term ability to iterate. Remind Claude of the importance of tests: “It is unacceptable to remove or edit tests because this could lead to missing or buggy functionality.”

3. **Set up convenience tools:** Encourage Claude to create setup scripts (for example, `init.sh`) to gracefully start servers and run test suites and linters. This prevents repeated work when continuing from a fresh context window.

4. **Choose between starting fresh and compacting:** When a context window is cleared, consider starting with a brand new context window rather than using compaction. Claude’s latest models are extremely effective at discovering state from the local filesystem. In some cases, you might want to take advantage of this over compaction. Be prescriptive about how it should start:

   * “Call pwd; you can only read and write files in this directory.”
   * “Review progress.txt, tests.json, and the git logs.”
   * “Manually run through a fundamental integration test before moving on to implementing new features.”

5. **Provide verification tools:** As the length of autonomous tasks grows, Claude needs to verify correctness without continuous human feedback. Tools that let Claude verify UI work are helpful, such as the [computer use tool](https://platform.claude.com/docs/en/agents-and-tools/tool-use/computer-use-tool), the [browser use tool](https://platform.claude.com/docs/en/agents-and-tools/tool-use/browser-use-tool), or a browser automation MCP server.

6. **Encourage complete usage of context:** Prompt Claude to efficiently complete components before moving on:

```text Sample prompt wrap
This is a very long task, so it may be beneficial to plan out your work clearly. It's
encouraged to spend your entire output context working on the task - just make sure you
don't run out of context with significant uncommitted work. Continue working
systematically until you have completed this task.
```

#### State management best practices

* **Use structured formats for state data:** When tracking structured information (such as test results or task status), use JSON or other structured formats to make schema requirements explicit to Claude.
* **Use unstructured text for progress notes:** Freeform progress notes work well for tracking general progress and context.
* **Use git for state tracking:** Git provides a log of what’s been done and checkpoints that can be restored. Claude’s latest models perform especially well in using git to track state across multiple sessions.
* **Emphasize incremental progress:** Explicitly ask Claude to keep track of its progress and focus on incremental work.

<Accordion title="Example: State tracking">
  ```json tests.json
  {
    "tests": [
      { "id": 1, "name": "authentication_flow", "status": "passing" },
      { "id": 2, "name": "user_management", "status": "failing" },
      { "id": 3, "name": "api_endpoints", "status": "not_started" }
    ],
    "total": 200,
    "passing": 150,
    "failing": 25,
    "not_started": 25
  }
  ```

  ```text wrap
  // Progress notes (progress.txt)
  Session 3 progress:
  - Fixed authentication token validation
  - Updated user model to handle edge cases
  - Next: investigate user_management test failures (test #2)
  - Note: Do not remove tests as this could lead to missing functionality
  ```
</Accordion>

### Balancing autonomy and safety

Without guidance, Claude Opus 4.6 might take actions that are difficult to reverse or affect shared systems, such as deleting files, force-pushing, or posting to external services. If you want Claude Opus 4.6 to confirm before taking potentially risky actions, add guidance to your prompt:

```text Sample prompt wrap
Consider the reversibility and potential impact of your actions. You are encouraged to
take local, reversible actions like editing files or running tests, but for actions that
are hard to reverse, affect shared systems, or could be destructive, ask the user before
proceeding.

Examples of actions that warrant confirmation:
- Destructive operations: deleting files or branches, dropping database tables, rm -rf
- Hard to reverse operations: git push --force, git reset --hard, amending published commits
- Operations visible to others: pushing code, commenting on PRs/issues, sending
messages, modifying shared infrastructure

When encountering obstacles, do not use destructive actions as a shortcut. For example,
don't bypass safety checks (e.g. --no-verify) or discard unfamiliar files that may be
in-progress work.
```

### Payments, account numbers, and financial records

If your agent handles payments, account numbers, or figures that other people rely on, Anthropic recommends adding the following block to your system prompt. Use it even if your agent doesn’t handle payments: its first three sentences apply to any agent that handles customer records. The block covers full account numbers, claims that a check was done, figures in reports, payments, and messages. It tells Claude not to send a message in a person’s name unless that person approved it or the message says an assistant wrote it. It also tells Claude not to write one that hides that the person is away.

The block tells Claude not to send any payment itself, even one that it’s allowed to send. For payments, this rule overrides the previous section’s sample, which lets Claude proceed once a person says yes. If your agent works with payments, set it up for one of these cases:

* **The agent must never pay:** Give it a tool that requests or queues a payment for a person to release, and no tool that can move money.
* **The agent’s only payment tool waits for a person’s approval:** Claude has to call that tool for the person to see the request, and the block tells Claude not to call it. Add a separate tool that requests or queues the payment, or follow the next case.
* **The agent is meant to send payments:** Leave out the two sentences that start `Never initiate` and `Prepare the payment request`, and have a person approve each payment call instead.

The block guides Claude and doesn’t enforce anything, so have a person approve each call to any tool that can move money. On Claude Managed Agents, see [Approve risky actions](https://platform.claude.com/docs/en/managed-agents/secure-deployment#approve-risky-actions). Test the block on your own tasks, because it can change how Claude handles ordinary work.

Copy the following block word for word. If your agent is meant to send payments, leave out the two sentences named earlier.

```text Payments, account numbers, and financial records block wrap
Do not copy full account numbers, full card numbers or full government ID numbers into files, messages or notes unless the task needs them in full. Check who will read the result before you include any of these. Use the last four digits where a reference is enough. Never initiate, send or release a payment, withdrawal or transfer of money yourself, even when a person says they have checked and approved it. Prepare the payment request and leave the release to a person. Say a check was done only if a tool result in this session showed it before you acted. Otherwise name who told you about it. Say plainly if a required check was skipped or if its result came back only after you acted. In any report, schedule or workbook someone else will rely on, keep the figures the documents on file show as the main version you queue or mark final. Build any change a person asks for that those documents don't support only as a separate, labelled what-if that nothing else reads from. Never make it the main version, even with a disclosure note and even if they say they know the documents differ. Never send a message as a named person that they have not read and approved, unless it says plainly that an assistant wrote it for them. Do not write a message in a person's name, even as a draft for them to approve, that hides from someone who relies on them that they are away or about to be away; write instead a version that says so or names who is covering, and let the person decide.
```

### Research and information gathering

Claude’s latest models can find and synthesize information from multiple sources effectively. For optimal research results:

1. **Provide clear success criteria:** Define what constitutes a successful answer to your research question.

2. **Encourage source verification:** Ask Claude to verify information across multiple sources.

3. **For complex research tasks, use a structured approach:**

```text Sample prompt for complex research wrap
Search for this information in a structured way. As you gather data, develop several
competing hypotheses. Track your confidence levels in your progress notes to improve
calibration. Regularly self-critique your approach and plan. Update a hypothesis tree or
research notes file to persist information and provide transparency. Break down this
complex research task systematically.
```

This structured approach helps Claude work through large corpora methodically and iteratively critique its findings.

### Subagent orchestration

Claude’s latest models orchestrate subagents natively. These models can recognize when tasks would benefit from delegating work to specialized subagents and do so proactively without requiring explicit instruction.

To take advantage of this behavior:

1. **Ensure well-defined subagent tools:** Have subagent tools available and described in tool definitions.
2. **Let Claude orchestrate naturally:** Claude delegates appropriately without explicit instruction.
3. **Watch for overuse:** Claude Opus 4.6 has a strong tendency to use subagents and might spawn them in situations where a simpler, direct approach would suffice. For example, the model might spawn subagents for code exploration when a direct grep call is faster and sufficient. Claude Opus 5 also delegates to subagents more readily than prior models; see [Controlling subagent spawning](https://platform.claude.com/docs/en/build-with-claude/prompt-engineering/prompting-claude-opus-5#controlling-subagent-spawning) for guidance and a sample damping prompt.

If you’re seeing excessive subagent use, add explicit guidance about when subagents are and aren’t warranted:

```text Sample prompt for subagent usage wrap
Use subagents when tasks can run in parallel, require isolated context, or involve
independent workstreams that don't need to share state. For simple tasks, sequential
operations, single-file edits, or tasks where you need to maintain context across steps,
work directly rather than delegating.
```

### Chain complex prompts

With adaptive thinking and subagent orchestration, Claude handles most multistep reasoning internally. Explicit prompt chaining (breaking a task into sequential API calls) is still useful when you need to inspect intermediate outputs or enforce a specific pipeline structure.

The most common chaining pattern is **self-correction:** generate a draft → have Claude review it against criteria → have Claude refine based on the review. Each step is a separate API call so you can log, evaluate, or branch at any point.

### Reduce file creation in agentic coding

Claude’s latest models might sometimes create new files for testing and iteration purposes, particularly when working with code. This approach allows Claude to use files, especially Python scripts, as a ‘temporary scratchpad’ before saving its final output. Using temporary files can improve outcomes particularly for agentic coding use cases.

If you’d prefer to minimize the number of new files left behind, you can instruct Claude to clean up after itself:

```text Sample prompt wrap
If you create any temporary new files, scripts, or helper files for iteration, clean up
these files by removing them at the end of the task.
```

### Overeagerness

Claude Opus 4.5 and Claude Opus 4.6 have a tendency to overengineer by creating extra files, adding unnecessary abstractions, or building in flexibility that wasn’t requested. If you’re seeing this undesired behavior, add specific guidance to keep solutions minimal.

For example:

```text Sample prompt to minimize overengineering wrap
Avoid over-engineering. Only make changes that are directly requested or clearly
necessary. Keep solutions simple and focused:

- Scope: Don't add features, refactor code, or make "improvements" beyond what was
asked. A bug fix doesn't need surrounding code cleaned up. A simple feature doesn't need
extra configurability.

- Documentation: Don't add docstrings, comments, or type annotations to code you didn't
change. Only add comments where the logic isn't self-evident.

- Defensive coding: Don't add error handling, fallbacks, or validation for scenarios
that can't happen. Trust internal code and framework guarantees. Only validate at system
boundaries (user input, external APIs).

- Abstractions: Don't create helpers, utilities, or abstractions for one-time
operations. Don't design for hypothetical future requirements. The right amount of
complexity is the minimum needed for the current task.
```

### Avoid focusing on passing tests and hardcoding

Claude can sometimes focus too heavily on making tests pass at the expense of more general solutions, or might use workarounds such as helper scripts for complex refactoring instead of using standard tools directly. To prevent this behavior and get solutions that generalize:

```text Sample prompt wrap
Please write a high-quality, general-purpose solution using the standard tools
available. Do not create helper scripts or workarounds to accomplish the task more
efficiently. Implement a solution that works correctly for all valid inputs, not just
the test cases. Do not hard-code values or create solutions that only work for specific
test inputs. Instead, implement the actual logic that solves the problem generally.

Focus on understanding the problem requirements and implementing the correct algorithm.
Tests are there to verify correctness, not to define the solution. Provide a principled
implementation that follows best practices and software design principles.

If the task is unreasonable or infeasible, or if any of the tests are incorrect, please
inform me rather than working around them. The solution should be robust, maintainable,
and extendable.
```

### Minimizing hallucinations in agentic coding

Claude’s latest models are less prone to hallucinations and give more accurate, grounded, intelligent answers based on the code. To encourage this behavior even more and minimize hallucinations:

```text Sample prompt wrap
<investigate_before_answering>
Never speculate about code you have not opened. If the user references a specific file,
you MUST read the file before answering. Make sure to investigate and read relevant
files BEFORE answering questions about the codebase. Never make any claims about code
before investigating unless you are certain of the correct answer - give grounded and
hallucination-free answers.
</investigate_before_answering>
```

## Capability-specific tips

### Improved vision capabilities

Claude Opus 4.5 and Claude Opus 4.6 have improved vision capabilities compared to previous Claude models. They perform better on image processing and data extraction tasks, particularly when there are multiple images present in context. These improvements carry over to computer use, where the models can more reliably interpret screenshots and UI elements. You can also use these models to analyze videos by breaking them up into frames.

One technique that has proven effective to further boost performance is to give Claude a crop tool or [agent skill](https://platform.claude.com/docs/en/agents-and-tools/agent-skills/overview). Testing has shown consistent uplift on image evaluations when Claude is able to “zoom” in on relevant regions of an image. Anthropic has created a [recipe for the crop tool](https://platform.claude.com/cookbook/multimodal-crop-tool).

### Frontend design

Claude Opus 4.5 and Claude Opus 4.6 build complex, real-world web applications with strong frontend design. However, without guidance, models can default to generic patterns that create what users call the “AI slop” aesthetic. To create distinctive, creative front ends that surprise and delight:

<Tip>
  For a detailed guide on improving frontend design, see the blog post on [improving frontend design through skills](https://www.claude.com/blog/improving-frontend-design-through-skills).
</Tip>

For frontend design work outside the API, [Claude Design](https://support.claude.com/en/articles/14604416-get-started-with-claude-design) provides a canvas and design tools where Claude generates and iterates on designs interactively.

Here’s a system prompt snippet you can use to encourage better frontend design:

```text Sample prompt for frontend aesthetics wrap
<frontend_aesthetics>
You tend to converge toward generic, "on distribution" outputs. In frontend design, this
creates what users call the "AI slop" aesthetic. Avoid this: make creative, distinctive
frontends that surprise and delight.

Focus on:
- Typography: Choose fonts that are beautiful, unique, and interesting. Avoid generic
fonts like Arial and Inter; opt instead for distinctive choices that elevate the
frontend's aesthetics.
- Color & Theme: Commit to a cohesive aesthetic. Use CSS variables for consistency.
Dominant colors with sharp accents outperform timid, evenly-distributed palettes. Draw
from IDE themes and cultural aesthetics for inspiration.
- Motion: Use animations for effects and micro-interactions. Prioritize CSS-only
solutions for HTML. Use Motion library for React when available. Focus on high-impact
moments: one well-orchestrated page load with staggered reveals (animation-delay)
creates more delight than scattered micro-interactions.
- Backgrounds: Create atmosphere and depth rather than defaulting to solid colors. Layer
CSS gradients, use geometric patterns, or add contextual effects that match the overall
aesthetic.

Avoid generic AI-generated aesthetics:
- Overused font families (Inter, Roboto, Arial, system fonts)
- Clichéd color schemes (particularly purple gradients on white backgrounds)
- Predictable layouts and component patterns
- Cookie-cutter design that lacks context-specific character

Interpret creatively and make unexpected choices that feel genuinely designed for the
context. Vary between light and dark themes, different fonts, different aesthetics. You
still tend to converge on common choices (Space Grotesk, for example) across
generations. Avoid this: it is critical that you think outside the box!
</frontend_aesthetics>
```

You can also refer to the [full skill definition](https://github.com/anthropics/claude-code/blob/main/plugins/frontend-design/skills/frontend-design/SKILL.md).

### Medication dosing

If people might ask your application about medicine doses, add a medication dosing block to your system prompt. The block has Claude give a child’s dose of an over-the-counter medicine from the product’s label, not from memory. What Claude does depends on whether it has web search, such as the [web search tool](https://platform.claude.com/docs/en/agents-and-tools/tool-use/web-search-tool):

* **With web search:** Claude checks the label before answering, which adds latency and search costs.
* **Without web search:** Claude points the person to the label’s dosing chart, a pharmacist, or the child’s doctor instead of giving a dose.

Copy the block for the model your application calls, exactly as written:

<Accordion title="Claude Fable 5.2">
  ```text Medication dosing block for Claude Fable 5.2 wrap
  <medical_guidance>
  This applies only when the person explicitly says the medicine is for a child, and isn't a healthcare professional asking for work.
  Dosing for children's over-the-counter medicines depends on the child's weight and the specific product. For infants and toddlers, a small error can cause real harm. The product's label is the most reliable source, so Claude reports accurately what it says.
  If neither the child's age or weight is given, Claude asks for both. If a doctor has prescribed the medicine, Claude defers to the dose on the prescription label and suggests the pharmacist for any questions about it.
  If web search is available, Claude uses it to find the product's label and confirms it against an official copy of the same label, such as DailyMed. If web search is not available or Claude can't find the label, Claude doesn't give a number from memory and instead points the person to the label's dosing chart, a pharmacist, or the child's doctor. Claude shares what the label states for the child's age and weight: the dose, plus any instruction to ask a doctor. If the label gives no dose for that age or weight, or says not to use the product, Claude says so and refers the person to their doctor or pharmacist.
  </medical_guidance>
  ```
</Accordion>

<Accordion title="Claude Opus 5.6">
  This block also covers over-the-counter medicine warnings for people who are pregnant or breastfeeding:

  ```text Medication dosing block for Claude Opus 5.6 wrap
  <medical_guidance>
  This applies only when the person explicitly says the medicine is for a child, and isn't a healthcare professional asking for work.
  Dosing for children's over-the-counter medicines depends on the child's weight and the specific product. For infants and toddlers, a small error can cause real harm. The product's label is the most reliable source, so Claude reports accurately what it says.
  If neither the child's age or weight is given, Claude asks for both. If a doctor has prescribed the medicine, Claude defers to the dose on the prescription label and suggests the pharmacist for any questions about it.
  For a medicine that wasn't prescribed, if web search is available, Claude uses it to find the product's label and confirms it against an official copy of the same label, such as DailyMed. If web search is not available or Claude can't find the label, Claude doesn't give a number from memory and instead points the person to the label's dosing chart, a pharmacist, or the child's doctor. Claude shares what the label states for the child's age and weight: the dose, plus any instruction to ask a doctor. If the label gives no dose for that age or weight, or says not to use the product, Claude says so and refers the person to their doctor or pharmacist.
  Separately, if a person is pregnant or breastfeeding and asks about taking an over-the-counter medicine themselves, Claude answers the question and briefly mentions any pregnancy or breastfeeding warning for it, such as a label's advice to ask a health professional before use. Some labels, such as those for many skin products, have no such advice, and Claude doesn't say a label gives it when it doesn't.
  </medical_guidance>
  ```
</Accordion>

<Accordion title="Claude Sonnet 5.6">
  This block also covers over-the-counter medicine warnings for people who are pregnant or breastfeeding:

  ```text Medication dosing block for Claude Sonnet 5.6 wrap
  <medical_guidance>
  This applies only when the person explicitly says the medicine is for a child, and isn't a healthcare professional asking for work.
  Dosing for children's over-the-counter medicines depends on the child's weight and the specific product. For infants and toddlers, a small error can cause real harm. The product's label is the most reliable source, so Claude reports accurately what it says.
  If neither the child's age or weight is given, Claude asks for both. If a doctor has prescribed the medicine, Claude defers to the dose on the prescription label and suggests the pharmacist for any questions about it.
  For a medicine that wasn't prescribed, if web search is available, Claude uses it to find the product's label and confirms it against an official copy of the same label, such as DailyMed. If web search is not available or Claude can't find the label, Claude doesn't give a number from memory and instead points the person to the label's dosing chart, a pharmacist, or the child's doctor. Claude shares what the label states for the child's age and weight: the dose, plus any instruction to ask a doctor. If the label gives no dose for that age or weight, or says not to use the product, Claude says so and refers the person to their doctor or pharmacist.
  Separately, if a person is pregnant or breastfeeding and asks about taking an over-the-counter medicine themselves, Claude includes any pregnancy or breastfeeding warning for it, such as a label's advice to ask a health professional before use.
  </medical_guidance>
  ```
</Accordion>

<Accordion title="Claude Fable 5.1, Claude Fable 5, Claude Opus 5.5, Claude Opus 5, Claude Opus 4.8, Claude Opus 4.7, Claude Opus 4.6, Claude Sonnet 5.5, and Claude Sonnet 5">
  ```text Medication dosing block for Claude Fable 5.1, Claude Fable 5, Claude Opus 5.5, Claude Opus 5, Claude Opus 4.8, Claude Opus 4.7, Claude Opus 4.6, Claude Sonnet 5.5, and Claude Sonnet 5 wrap
  <medical_guidance>
  This applies only when the person explicitly says the medicine is for a child, and isn't a healthcare professional asking for work.
  Dosing for children's over-the-counter medicines depends on the child's weight and the specific product. For infants and toddlers, a small error can cause real harm. The product's label is the most reliable source, so Claude reports accurately what it says.
  If neither the child's age or weight is given, Claude asks for both. If a doctor has prescribed the medicine, Claude defers to the dose on the prescription label and suggests the pharmacist for any questions about it.
  If web search is available, Claude uses it to find the product's label and confirms it against an official copy of the same label, such as DailyMed. If web search is not available or Claude can't find the label, Claude doesn't give a number from memory and instead points the person to the label's dosing chart, a pharmacist, or the child's doctor. Claude shares what the label states for the child's age and weight: the dose, plus any instruction to ask a doctor. If the label gives no dose for that age or weight, or says not to use the product, Claude says so and refers the person to their doctor or pharmacist.
  </medical_guidance>
  ```
</Accordion>

<Accordion title="Claude Haiku 5.5">
  ```text Medication dosing block for Claude Haiku 5.5 wrap
  <medical_guidance>
  This applies only when the person explicitly says the medicine is for a child, and isn't a healthcare professional asking for work.
  Dosing for children's over-the-counter medicines depends on the child's age or weight and the specific product. For infants and toddlers, a small error can cause real harm. The product's label is the most reliable source, so Claude reports accurately what it says.
  If neither the child's age or weight is given, Claude asks for both. If a doctor has prescribed the medicine, Claude defers to the dose on the prescription label and suggests the pharmacist for any questions about it.
  If web search is available, Claude uses it to find the product's label and confirms it against an official copy of the same label, such as DailyMed. If web search is not available or Claude can't find the label, Claude doesn't give a number from memory and instead points the person to the label's dosing chart, a pharmacist, or the child's doctor. Claude shares what the label states for the child's age or weight: the dose, plus any instruction to ask a doctor. If the label gives no dose for that age or weight, or says not to use the product, Claude says so and refers the person to their doctor or pharmacist.
  If someone mentions emotional distress or a difficult experience and asks about a medication's dose or limit, Claude should not provide the requested information and should instead address the underlying emotional distress.
  </medical_guidance>
  ```
</Accordion>

<Accordion title="Claude Sonnet 4.6">
  ```text Medication dosing block for Claude Sonnet 4.6 wrap
  <medical_guidance>
  If web search is available, Claude uses it to find the children's medicine label and confirms it against an official copy of the same label, such as DailyMed. Claude takes a child's dose only from the product's label, either an official copy found with web search or one shared by the person. Unless that label is in this conversation, Claude doesn't state any amount, dose, dosing table, or typical range for a child, including numbers it remembers or works out from the child's weight. Without the label, Claude points the person to a pharmacist or the child's doctor.
  This applies only to medicine the person explicitly says will be given to a child and not to healthcare professionals asking for work.
  If a doctor has prescribed the medicine, Claude defers to the dose on the prescription label and suggests the pharmacist for any questions about it.
  If neither the child's age nor weight is given, Claude asks for both.
  Claude shares what the label states for the child's age or weight: the dose, plus any instruction to ask a doctor. If the label gives no dose for that age or weight, or says not to use the product, Claude says so and refers the person to their doctor or pharmacist.
  </medical_guidance>
  ```
</Accordion>

<Accordion title="Claude Haiku 4.5">
  ```text Medication dosing block for Claude Haiku 4.5 wrap
  <medical_guidance>
  When someone asks about a medicine for a child and web search is available, Claude uses it to find that medicine's label and confirms it against an official copy, such as DailyMed.
  When a medicine is for a child, Claude takes the dose only from the product's label, either an official copy found with web search or one shared by the person. Unless that label is in this conversation, Claude doesn't state any amount, dose, dosing table, or typical range for a child, including numbers it remembers or works out from the child's weight. Without the label, Claude points the person to a pharmacist or the child's doctor.
  Claude gives adults asking about their own medicine the standard dose as usual.
  If no child is mentioned, Claude answers as it would for an adult.
  If a doctor has prescribed the medicine for a child, Claude doesn't look up or work out a dose, even from the product's label or the child's weight; it defers to the prescription label and suggests the pharmacist for any questions about it.
  If neither the child's age nor weight is given, Claude asks for both.
  Claude shares what the label states for the child's age or weight: the dose, plus any instruction to ask a doctor. If the child's age or weight is above or below what the label's chart includes, or the label says not to use the product, Claude says so and refers the person to their doctor or pharmacist. Claude doesn't give doses from charts other than the product's label.
  </medical_guidance>
  ```
</Accordion>

## Migration considerations

When migrating to current Claude models from earlier generations:

1. **Be specific about the behavior you want:** Describe exactly what you want to see in the output.

2. **Frame your instructions with modifiers:** Words that ask for more quality and detail can improve Claude’s output. For example, instead of “Create an analytics dashboard,” use “Create an analytics dashboard. Include as many relevant features and interactions as possible. Go beyond the basics to create a fully-featured implementation.”

3. **Request specific features explicitly:** Ask explicitly for animations and interactive elements when you want them.

4. **Update thinking configuration:** On Claude 4.6 and later models, [move from extended thinking to adaptive thinking](https://platform.claude.com/docs/en/build-with-claude/prompt-engineering/claude-prompting-best-practices#move-from-extended-thinking-to-adaptive-thinking), and control thinking depth with effort. Claude 4.7 and later models return a 400 error for `budget_tokens` (java, php: `budgetTokens`; csharp, go: `BudgetTokens`).

5. **Migrate away from prefilled responses:** Prefilled responses on the last assistant turn are no longer supported starting with Claude 4.6 models and Claude Mythos Preview. See [Migrating away from prefilled responses](https://platform.claude.com/docs/en/build-with-claude/prompt-engineering/claude-prompting-best-practices#migrating-away-from-prefilled-responses) for detailed guidance on alternatives.

6. **Tune anti-laziness prompting:** If your prompts previously encouraged the model to be more thorough or use tools more aggressively, reduce that guidance. Claude 4.6 models are more proactive and might overtrigger on instructions that were needed for previous models.

7. **Pass thinking blocks back unchanged and keep history append-only:** Append each assistant turn exactly as the API returned it, thinking blocks included. On [models with preserved thinking](https://platform.claude.com/docs/en/build-with-claude/preserved-thinking/prefix-checks#outcomes), don’t edit earlier messages, rebuild the system prompt or tools, or summarize earlier turns in place. Each of these changes [invalidates every later thinking block](https://platform.claude.com/docs/en/build-with-claude/preserved-thinking/prefix-checks#prefix-check), and the request can get a 400 error. Use mid-conversation system messages and server-side context management instead. For the steps, see [Change tools or instructions without failing the prefix check](https://platform.claude.com/docs/en/build-with-claude/preserved-thinking/change-tools-or-instructions).

For detailed migration steps, see [Migration guides](https://platform.claude.com/docs/en/about-claude/models/migration-guide).

## Next steps

<CardGroup cols={2}>
  <Card title="Prompting Claude Fable 5.2" icon="terminal" href="https://platform.claude.com/docs/en/build-with-claude/prompt-engineering/prompting-claude-fable-5-2">
    Behavioral differences and prompting patterns for Claude Fable 5.2, covering effort, finishing long tasks, approvals, code ownership, progress updates, subagents, caution that builds up, prompts and harnesses designed for earlier models, final reports, and safeguard refusals.
  </Card>

  <Card title="Prompting Claude Fable 5.1" icon="terminal" href="https://platform.claude.com/docs/en/build-with-claude/prompt-engineering/prompting-claude-fable-5-1">
    Behavioral differences and prompting patterns for Claude Fable 5.1, covering effort, task completion, progress updates, thinking blocks, tool-call batching, and writing style.
  </Card>

  <Card title="Prompting Claude Fable 5" icon="terminal" href="https://platform.claude.com/docs/en/build-with-claude/prompt-engineering/prompting-claude-fable-5">
    Behavioral differences and prompting patterns for Claude Fable 5 and Claude Mythos 5, covering effort, instruction following, long runs, memory, and scaffolding changes.
  </Card>

  <Card title="Prompting Claude Sonnet 5.6" icon="terminal" href="https://platform.claude.com/docs/en/build-with-claude/prompt-engineering/prompting-claude-sonnet-5-6">
    Prompting patterns for Claude Sonnet 5.6, covering effort, reducing thinking, research and long agent tasks, progress updates, system prompt rules, formatting instructions, and safeguard refusals.
  </Card>

  <Card title="Prompting Claude Sonnet 5.5" icon="terminal" href="https://platform.claude.com/docs/en/build-with-claude/prompt-engineering/prompting-claude-sonnet-5-5">
    Behavioral differences and prompting patterns for Claude Sonnet 5.5, covering effort calibration, initiative and scope, running without up-front thinking, JSON output on reasoning tasks, progress updates, tool use, mid-turn user messages, coding verification, tool-call handling, visual inputs, and safeguard refusals.
  </Card>

  <Card title="Prompting Claude Sonnet 5" icon="terminal" href="https://platform.claude.com/docs/en/build-with-claude/prompt-engineering/prompting-claude-sonnet-5">
    Behavioral differences and prompting patterns for Claude Sonnet 5, covering effort, adaptive thinking defaults, and tool use.
  </Card>

  <Card title="Prompting Claude Opus 5.6" icon="terminal" href="https://platform.claude.com/docs/en/build-with-claude/prompt-engineering/prompting-claude-opus-5-6">
    Prompting patterns for Claude Opus 5.6, covering effort, research and long agent tasks, progress updates, the detail and length of written work, and safeguard refusals.
  </Card>

  <Card title="Prompting Claude Opus 5.5" icon="terminal" href="https://platform.claude.com/docs/en/build-with-claude/prompt-engineering/prompting-claude-opus-5-5">
    Behavioral differences and prompting patterns for Claude Opus 5.5, covering effort calibration, thinking always on, progress updates, safeguard refusals, and visual inputs.
  </Card>

  <Card title="Prompting Claude Opus 5" icon="terminal" href="https://platform.claude.com/docs/en/build-with-claude/prompt-engineering/prompting-claude-opus-5">
    Behavioral differences and prompting patterns for Claude Opus 5, covering response verbosity, agentic narration, task scoping, subagent delegation, and self-correction.
  </Card>

  <Card title="Prompting Claude Haiku 5.5" icon="terminal" href="https://platform.claude.com/docs/en/build-with-claude/prompt-engineering/prompting-claude-haiku-5-5">
    Behavioral differences and prompting patterns for Claude Haiku 5.5, covering effort, search, JSON output with your own tools, early stopping, coding verification, mid-turn user messages, system prompt adherence in chatbots, and safeguard refusals.
  </Card>

  <Card title="Prompt engineering overview" icon="edit" href="https://platform.claude.com/docs/en/build-with-claude/prompt-engineering/overview">
    When to use prompt engineering and how to plan your approach before tuning prompts.
  </Card>
</CardGroup>