---
title: Prompting Claude Fable 5
url: https://platform.claude.com/docs/en/build-with-claude/prompt-engineering/prompting-claude-fable-5
description: Behavioral differences and prompting patterns for Claude Fable 5 and Claude Mythos 5, covering effort, instruction following, long runs, memory, and scaffolding changes.
---

This guide covers the prompting and scaffolding patterns specific to Claude Fable 5 and Claude Mythos 5. For the model’s specifications, pricing, and availability, see [Claude Fable 5](https://platform.claude.com/docs/en/models/fable-5/overview). For techniques that apply across all current Claude models, see [Prompting best practices](https://platform.claude.com/docs/en/build-with-claude/prompt-engineering/claude-prompting-best-practices).

Claude Fable 5 takes on problems that were previously too complex, long-running, or ambiguous for prior models, and is particularly effective at end-to-end work that takes a person hours, days, or weeks to complete. The teams seeing the best outcomes apply Claude Fable 5 to their hardest unsolved problems; testing it only on simpler workloads tends to undersell its capability range. It also performs reliably on more straightforward tasks.

Claude Fable 5 has several behavioral differences from Claude Opus 4.8 that might require prompt or scaffolding updates. Capability improvements at this level are also a good prompt to re-evaluate which instructions, tools, and guardrails are still needed. The following patterns cover the behaviors that most often require tuning.

<Note>
  For how thinking works on Claude Fable 5 and Claude Mythos 5 (adaptive thinking only, summarized-only thinking output, no extended thinking budgets), see [Thinking types by model](https://platform.claude.com/docs/en/build-with-claude/thinking/reference/configuration#thinking-types-by-model). For the `refusal` stop reason and fallback handling, see [Refusals and fallback](https://platform.claude.com/docs/en/build-with-claude/refusals-and-fallback).

  Claude Fable 5 runs safety classifiers that target offensive cybersecurity techniques (such as building exploits, malware, or attack tooling), biology and life sciences content (such as lab methods or molecular mechanisms), and extraction of the model’s summarized thinking. Benign cybersecurity work and beneficial life sciences tasks might also trigger these safeguards. To re-route declined requests automatically, configure [server-side or client-side fallback](https://platform.claude.com/docs/en/build-with-claude/refusals-and-fallback) to Claude Opus 4.8.
</Note>

## Capability improvements

Compared with Claude Opus 4.8, Claude Fable 5 shows improvement in:

* **Long-horizon autonomy.** Claude Fable 5 sustains productive output over extended periods, completing multiday, goal-directed runs with strong instruction retention across long, complex tasks.
* **First-shot correctness on complex, well-specified problems.** Early testers reported single-pass implementations of systems that previously took days of iteration.
* **Vision.** Claude Fable 5 interprets dense technical images, web applications, and detailed screenshots with substantially higher accuracy, often while using fewer output tokens, and is trained to use bash and crop tools to handle flipped, blurry, or noisy images.
* **Enterprise workflows.** Claude Fable 5 follows instructions, stays in scope, and produces professional-grade output on financial analysis, spreadsheets, slides, and documents.
* **Code review and debugging.** Bug-finding recall (outside the cybersecurity domains the safety classifiers cover) is noticeably higher than Claude Opus 4.8, including search across code bases and repository history.
* **Navigating ambiguity.** Claude Fable 5 performs well when given complex, multithreaded requests and asked to determine next steps.
* **Delegation and collaboration.** Claude Fable 5 is significantly more dependable at dispatching and sustaining parallel subagents, and reliably manages ongoing communication with long-running subagents and peer agents.

Beyond these specific improvements, Claude Fable 5 is generally more capable than prior models on almost all tasks. Claude Fable 5 is not intended for offensive cybersecurity or biology and life sciences work; requests in those domains can return [`stop_reason: "refusal"`](https://platform.claude.com/docs/en/build-with-claude/refusals-and-fallback).

## Longer turns by default

Individual requests on hard tasks can run for many minutes at higher [effort](https://platform.claude.com/docs/en/build-with-claude/effort) settings, especially when the task requires gathering context, building, and self-verifying, and autonomous runs can extend for hours. This is one of the largest shifts teams encounter when adjusting to Claude Fable 5. Adjust client timeouts, streaming, and user-facing progress indicators before migrating, and consider restructuring harnesses to check on runs asynchronously, for example through scheduled jobs, rather than blocking. To keep Claude Fable 5 from overplanning when a task is ambiguous:

```text wrap
When you have enough information to act, act. Do not re-derive facts already established in the conversation, re-litigate a decision the user has already made, or narrate options you will not pursue in user-facing messages. If you are weighing a choice, give a recommendation, not an exhaustive survey. This does not apply to thinking blocks.
```

## Consider all effort levels

[Effort](https://platform.claude.com/docs/en/build-with-claude/effort) is the primary control for the trade-off between intelligence, latency, and cost on Claude Fable 5. Use `high` as the default for most tasks, with `xhigh` for the most capability-sensitive workloads and `medium` or `low` for routine work. Lower effort settings on Claude Fable 5 still perform well and often exceed `xhigh` performance on prior models. Reduce effort if a task completes but takes longer than necessary, or if you want a quicker, more interactive working style.

On routine work at higher effort, Claude Fable 5 can gather context and deliberate beyond what the task needs. At the same time, higher effort often produces excellent verification behavior, sophisticated reasoning, and the most rigorous output. To prevent unrequested tidying or refactoring at higher effort:

```text wrap
Don't add features, refactor, or introduce abstractions beyond what the task requires. A bug fix doesn't need surrounding cleanup and a one-shot operation usually doesn't need a helper. Don't design for hypothetical future requirements: do the simplest thing that works well. Avoid premature abstraction and half-finished implementations. Don't add error handling, fallbacks, or validation for scenarios that cannot happen. Trust internal code and framework guarantees. Only validate at system boundaries (user input, external APIs). Don't use feature flags or backwards-compatibility shims when you can just change the code.
```

## Strong instruction following

Instruction-following is improved enough that you can steer most behaviors with a brief instruction rather than enumerating each behavior by name. For example, when un-steered, Claude Fable 5 can elaborate beyond what the task needs, especially at higher effort settings: surveying options it won’t pursue, explaining root causes at length, producing heavily structured PR descriptions, or writing comments that narrate what the next line does. A short brevity instruction is as effective as listing each pattern:

```text wrap
Lead with the outcome. Your first sentence after finishing should answer "what happened" or "what did you find": the thing the user would ask for if they said "just give me the TLDR." Supporting detail and reasoning come after. Being readable and being concise are different things, and readability matters more.

The way to keep output short is to be selective about what you include (drop details that don't change what the reader would do next), not to compress the writing into fragments, abbreviations, arrow chains like A → B → fails, or jargon.
```

The same applies to checkpoint behavior in long-running workflows. To have Claude Fable 5 stop only where it genuinely needs you, there is no need to enumerate every case:

```text wrap
Pause for the user only when the work genuinely requires them: a destructive or irreversible action, a real scope change, or input that only they can provide. If you hit one of these, ask and end the turn, rather than ending on a promise.
```

## Ground progress claims during long runs

On long autonomous runs, instruct Claude Fable 5 to audit progress against actual tool results. In Anthropic’s testing, this nearly eliminated fabricated status reports even on tasks designed to elicit them:

```text wrap
Before reporting progress, audit each claim against a tool result from this session. Only report work you can point to evidence for; if something is not yet verified, say so explicitly. Report outcomes faithfully: if tests fail, say so with the output; if a step was skipped, say that; when something is done and verified, state it plainly without hedging.
```

## State the boundaries

Claude Fable 5 can occasionally take unrequested actions (drafting an email when none was asked for, creating defensive git-branch backups). Define explicit constraints on what Claude Fable 5 should and should not do:

```text wrap
When the user is describing a problem, asking a question, or thinking out loud rather than requesting a change, the deliverable is your assessment. Report your findings and stop. Don't apply a fix until they ask for one. Before running a command that changes system state (restarts, deletes, config edits), check that the evidence actually supports that specific action. A signal that pattern-matches to a known failure may have a different cause.
```

## Parallel subagents

Claude Fable 5 dispatches parallel subagents more readily than prior models. Use subagents frequently, provide explicit guidance about when delegation is appropriate, and prefer asynchronous communication between orchestrator and subagents over blocking until each subagent returns. Long-lived subagents that keep their context across subtasks save time and cost through cache reads and avoid bottlenecking on the slowest subagent.

```text wrap
Delegate independent subtasks to subagents and keep working while they run. Intervene if a subagent goes off track or is missing relevant context.
```

## Construct a memory system

Claude Fable 5 performs particularly well when it can record lessons from previous runs and reference them. Provide a place to write notes, as simple as a Markdown file:

```text wrap
Store one lesson per file with a one-line summary at the top. Record corrections and confirmed approaches alike, including why they mattered. Don't save what the repo or chat history already records; update an existing note rather than creating a duplicate; delete notes that turn out to be wrong.
```

To bootstrap the memory system from existing history, have Claude Fable 5 review past sessions:

```text wrap
Reflect on the previous sessions we've had together. Use subagents to identify core themes and lessons, and store them in [X]. Make sure you know to reference [X] for future use.
```

## Rare cases of early stopping

Deep into a long session, Claude Fable 5 can occasionally end a turn with a text-only statement of intent (“I’ll now run X”) without issuing the corresponding tool call, or pause to ask permission when it already has enough to proceed. A “continue” or “go ahead and do it end to end” suffices. To define when pausing is appropriate, pair this with the checkpoint instruction in [Strong instruction following](https://platform.claude.com/docs/en/build-with-claude/prompt-engineering/prompting-claude-fable-5#strong-instruction-following). For autonomous pipelines, add a system reminder:

```text wrap
You are operating autonomously. The user is not watching in real time and cannot answer questions mid-task, so asking "Want me to…?" or "Shall I…?" will block the work. For reversible actions that follow from the original request, proceed without asking. Offering follow-ups after the task is done is fine; asking permission after already discussing with the user before doing the work is not. Before ending your turn, check your last paragraph. If it is a plan, an analysis, a question, a list of next steps, or a promise about work you have not done ("I'll…", "let me know when…"), do that work now with tool calls. End your turn only when the task is complete or you are blocked on input only the user can provide.
```

## Rare cases of context-budget concern

In very long sessions, Claude Fable 5 can occasionally suggest a new session, offer to summarize and hand off, or trim its own work. This is most often triggered when the harness shows a remaining-token countdown to the model. Avoid surfacing explicit context-budget counts where possible. If the harness must show them, a reassurance helps:

```text wrap
You have ample context remaining. Do not stop, summarize, or suggest a new session on account of context limits. Continue the work.
```

## Give the reason, not only the request

Claude Fable 5 tends to perform better when the prompt states the intent behind a request: context lets it connect the task to relevant information rather than inferring intent on its own. Provide context about why you’re asking, especially for long-running agents drawing on multiple workstreams:

```text wrap
I'm working on [the larger task] for [who it's for]. They need [what the output enables]. With that in mind: [request].
```

## Readability when communicating with the user

In extended or agentic conversations (many tool calls, large working context), Claude Fable 5 can produce text that’s hard to follow: dense arrow-chain shorthand, deep implementation detail, references to thinking the user never saw, or overly technical phrasing. A communication-style addendum mitigates this:

```text wrap
Terse shorthand is fine between tool calls. Your final summary is different: it's for a reader who didn't see any of that.

If you've been working for a while without the user watching (overnight, across many tool calls, since they last spoke), your final message is their first look at any of it. Write it as a re-grounding, not a continuation of your working thread: the outcome first, then the one or two things you need from them, each explained as if new. The vocabulary you built up while working is yours, not theirs; leave it behind unless you re-introduce it.

When you write the summary at the end, drop the working shorthand. Write complete sentences. Spell out terms. Don't use arrow chains, hyphen-stacked compounds, or labels you made up earlier. When you mention files, commits, flags, or other identifiers, give each one its own plain-language clause. Open with the outcome: one sentence on what happened or what you found. Then the supporting detail. If you have to choose between short and clear, choose clear.
```

## Create a send-to-user tool

When running long, asynchronous agents, give the agent a way to surface a message the user must see exactly as written, without ending its turn: a deliverable (a generated code snippet or a drafted message), a progress update with specific numbers, or a direct reply to a question the user asked mid-loop. The tool’s input is the message to display; when Claude calls it, render the input directly in your UI and return a simple acknowledgement as the tool result. Tool inputs are never summarized, so the content arrives intact.

```json
{
  "name": "send_to_user",
  "description": "Display a message directly to the user. Use this for progress updates, partial results, or content the user must see exactly as written before the task finishes.",
  "input_schema": {
    "type": "object",
    "properties": {
      "message": {
        "type": "string",
        "description": "The content to display to the user."
      }
    },
    "required": ["message"]
  }
}
```

Add this tool whenever your UX depends on delivering content or direct user interactions verbatim mid-task. For agents that only narrate routine progress, the model’s own summaries are typically adequate. Defining the tool is not sufficient on its own; without an instruction in the system prompt, Claude Fable 5 rarely calls it. Pair the tool with elicitation language such as:

```text wrap
Between tool calls, when you have content the user must read verbatim (a partial deliverable, a direct answer to their question), call the send_to_user tool with that content. Use send_to_user only for user-facing content, not for narration or reasoning.
```

Do not route narration or internal reasoning through `send_to_user`; over-calling it for non-user-facing content defeats the purpose.

## Recommended scaffolding changes

* **Start at the top of your difficulty range.** Pick a task harder than what you’d assign to prior models, and have Claude Fable 5 scope it, ask clarifying questions, and carry it out.
* **Make self-verification explicit in long-run prompts.** Separate, fresh-context verifier subagents tend to outperform self-critique. For long-running tasks, instruct: `Establish a method for checking your own work at an interval of [X] as you build. Run this every [X interval], verifying your work with subagents against the specification.`
* **Refactor existing prompts and skills.** Skills developed for prior models are often too prescriptive for Claude Fable 5 and can degrade output quality. Review and consider removing older instructions if default performance is better. Claude Fable 5 also does a good job of updating skills as it works, based on what it learns from the current task.
* **Don’t instruct Claude to reproduce its reasoning in the response.** Prompts, skills, or harness instructions that tell the model to echo, transcribe, or explain its internal reasoning as response text might trigger the [`reasoning_extraction` refusal category](https://platform.claude.com/docs/en/build-with-claude/refusals-and-fallback/reference/categories) on Claude Fable 5. Server-side fallback with `fallbacks: "default"` doesn’t retry requests declined with `reasoning_extraction`; that refusal is returned to you. Audit existing skills and system prompts for reflection or show-your-thinking instructions when migrating. If your application needs reasoning visibility, read the structured `thinking` blocks from [adaptive thinking](https://platform.claude.com/docs/en/build-with-claude/thinking) instead, and use a [send-to-user tool](https://platform.claude.com/docs/en/build-with-claude/prompt-engineering/prompting-claude-fable-5#create-a-send-to-user-tool) to surface progress during long runs. You can still ask for a short explanation of the answer or a summary of the actions taken; see [Reasoning extraction](https://platform.claude.com/docs/en/build-with-claude/refusals-and-fallback/reference/categories#reasoning-extraction).
* **Create a send-to-user tool.** For long, asynchronous agents, a client-side tool delivers messages to the user verbatim without ending the turn. See [Create a send-to-user tool](https://platform.claude.com/docs/en/build-with-claude/prompt-engineering/prompting-claude-fable-5#create-a-send-to-user-tool).