---
title: Prompting Claude Fable 5.1
url: https://platform.claude.com/docs/en/build-with-claude/prompt-engineering/prompting-claude-fable-5-1
description: Behavioral differences and prompting patterns for Claude Fable 5.1 and Claude Mythos 5.1, covering effort, progress updates, tool-call batching, conversation history, writing style, formatting, task completion, compaction summaries, scope and test coverage, search triggering, safeguard false positives, file edits, long outputs, subagents, and vision.
---

For the model’s specifications, pricing, and availability, see [Claude Fable 5.1](https://platform.claude.com/docs/en/models/fable-5-1/overview). For techniques that apply across Claude models, see [Prompting best practices](https://platform.claude.com/docs/en/build-with-claude/prompt-engineering/claude-prompting-best-practices).

Your existing Claude Fable 5 prompts should perform well on Claude Fable 5.1 without changes, but a handful of behavioral differences are worth knowing about. Start with the section that matches what you observe:

* Unsure which effort level to run, or latency and cost are higher than the task warrants: [Consider all effort levels](https://platform.claude.com/docs/en/build-with-claude/prompt-engineering/prompting-claude-fable-5-1#consider-all-effort-levels)
* Little or no text between tool calls: [Ask for user-facing progress updates](https://platform.claude.com/docs/en/build-with-claude/prompt-engineering/prompting-claude-fable-5-1#ask-for-user-facing-progress-updates)
* One tool call for each turn in agent loops: [Batch independent tool calls in agent loops](https://platform.claude.com/docs/en/build-with-claude/prompt-engineering/prompting-claude-fable-5-1#batch-independent-tool-calls-in-agent-loops)
* Requests fail with `bound to a different conversation`, or your harness edits earlier turns between requests: [Keep the conversation history append-only](https://platform.claude.com/docs/en/build-with-claude/prompt-engineering/prompting-claude-fable-5-1#keep-the-conversation-history-append-only)
* Prose runs long and dense: [Writing density](https://platform.claude.com/docs/en/build-with-claude/prompt-engineering/prompting-claude-fable-5-1#writing-density)
* Chat replies carry less structure than the content needs: [Formatting in chat](https://platform.claude.com/docs/en/build-with-claude/prompt-engineering/prompting-claude-fable-5-1#formatting-in-chat)
* Summaries reproduce source wording without marking it as a quotation: [Quoting retrieved sources](https://platform.claude.com/docs/en/build-with-claude/prompt-engineering/prompting-claude-fable-5-1#quoting-retrieved-sources)
* Turn ends before the work is done, or the model asks permission for work you already requested: [Finish the whole task](https://platform.claude.com/docs/en/build-with-claude/prompt-engineering/prompting-claude-fable-5-1#finish-the-whole-task)
* Client-side compaction summaries drop constraints, decisions, or exact details: [Tell the model what to preserve in compaction summaries](https://platform.claude.com/docs/en/build-with-claude/prompt-engineering/prompting-claude-fable-5-1#tell-the-model-what-to-preserve-in-compaction-summaries)
* Unrequested fixes or extensions, or more committed test files than the task called for: [Keep changes and tests to what the task asks for](https://platform.claude.com/docs/en/build-with-claude/prompt-engineering/prompting-claude-fable-5-1#keep-changes-and-tests-to-what-the-task-asks-for)
* Answers from memory instead of searching at low effort: [Search triggering at low effort](https://platform.claude.com/docs/en/build-with-claude/prompt-engineering/prompting-claude-fable-5-1#search-triggering-at-low-effort)
* Benign coding requests return `stop_reason: "refusal"`: [Reduce safeguard false positives](https://platform.claude.com/docs/en/build-with-claude/prompt-engineering/prompting-claude-fable-5-1#reduce-safeguard-false-positives)
* Whole files rewritten for small changes: [Prefer targeted edits over whole-file rewrites](https://platform.claude.com/docs/en/build-with-claude/prompt-engineering/prompting-claude-fable-5-1#prefer-targeted-edits-over-whole-file-rewrites)
* Long deliverables at `xhigh` or `max` effort take a long time or hit `max_tokens`: [Leave room for long outputs at xhigh and max effort](https://platform.claude.com/docs/en/build-with-claude/prompt-engineering/prompting-claude-fable-5-1#leave-room-for-long-outputs-at-xhigh-and-max-effort)
* Lead agent idles while subagents run: [Let the lead agent keep working while subagents run](https://platform.claude.com/docs/en/build-with-claude/prompt-engineering/prompting-claude-fable-5-1#let-the-lead-agent-keep-working-while-subagents-run)
* Answers about charts and dense images miss detail: [Give vision work tools to crop and zoom](https://platform.claude.com/docs/en/build-with-claude/prompt-engineering/prompting-claude-fable-5-1#give-vision-work-tools-to-crop-and-zoom)

<Note>
  Claude Fable 5.1 runs safety classifiers and can return `stop_reason: "refusal"`. See [Refusals and fallback](https://platform.claude.com/docs/en/build-with-claude/refusals-and-fallback) and [Reduce safeguard false positives](https://platform.claude.com/docs/en/build-with-claude/prompt-engineering/prompting-claude-fable-5-1#reduce-safeguard-false-positives).

  Prompts, skills, and tool descriptions that ask the model to write its thinking or reasoning might be declined with the `reasoning_extraction` category. Ask for a short explanation or a summary of the actions taken instead, or read the reasoning from [summarized thinking](https://platform.claude.com/docs/en/build-with-claude/thinking/reference/blocks#summaries) blocks (`display: "summarized"`). See [Reasoning extraction](https://platform.claude.com/docs/en/build-with-claude/refusals-and-fallback/reference/categories#reasoning-extraction).
</Note>

## Consider all effort levels

Start at the default [effort](https://platform.claude.com/docs/en/build-with-claude/effort) level, `high`, then test the other levels (`low`, `medium`, `xhigh`, and `max`) against your own evals. Effort is the primary control for trading off intelligence, latency, and cost on Claude Fable 5.1. Re-run the sweep even if you already ran one on Claude Fable 5: effort level names don’t correspond to the same amount of thinking across models.

Claude Fable 5.1’s capability gains over Claude Fable 5 show up across effort levels and are largest at the higher settings. At `medium`, results roughly match Claude Fable 5 at lower cost, so step down to `medium` or `low` where your evals show quality holds. At `low`, Claude Fable 5.1 is often competitive with Claude Opus and Claude Sonnet models on cost per task while scoring higher, so include it in the comparison wherever you’d otherwise run a smaller model at a higher effort level.

Two effort-specific behaviors have their own sections: at `low`, Claude Fable 5.1 calls search and retrieval tools less often (see [Search triggering at low effort](https://platform.claude.com/docs/en/build-with-claude/prompt-engineering/prompting-claude-fable-5-1#search-triggering-at-low-effort)), and at `xhigh` and `max` it can think for longer before writing a long deliverable (see [Leave room for long outputs at xhigh and max effort](https://platform.claude.com/docs/en/build-with-claude/prompt-engineering/prompting-claude-fable-5-1#leave-room-for-long-outputs-at-xhigh-and-max-effort)).

## Ask for user-facing progress updates

Claude Fable 5.1’s default behavior is to write fewer user-facing updates during long tool-calling turns than Claude Fable 5 does. This becomes more pronounced at higher effort and in longer tool chains. Users see the agent go quiet for minutes at a time, or a final message that covers only the last step rather than the whole task.

First, check that your client receives progress updates at all. The model’s short notes between tool calls, what it just found and what it’s doing next, come back as [progress-update `thinking` blocks](https://platform.claude.com/docs/en/build-with-claude/thinking/progress-updates), and those blocks are empty under the default `thinking.display` of `"omitted"`. Set `display: "updates"` (beta, `thinking-display-updates-2026-08-18` header) and render each non-empty `thinking` block as a status line, or set `"summarized"` to receive them along with summarized reasoning. If you aren’t requesting them, the model’s updates might simply not be reaching your users.

Second, audit your prompt for instructions that suppress narration. Some earlier models gave frequent updates while working, which led to system prompt lines such as “hold all findings for the final response.” Remove lines like that before adding anything.

If you still want more updates, for example when pair programming or in other human-in-the-loop work, add a short system prompt line that says when you want user-facing text from the model and what each update should contain:

```text wrap
Before you start, say in a line what you're about to do; brief updates while you work help the user follow along. Close with a short recap that stands on its own — what you found, what you did, and what's next — so a reader who only sees the last message has the full picture.
```

If your product collapses or hides tool output, tell the model. Otherwise it might run commands to “show” the user output that your UI never displays. Each time you send back tool output that your UI hides, follow it with the note in a [turn-scoped system message](https://platform.claude.com/docs/en/build-with-claude/mid-conversation-system-messages#turn-scoped-system-messages) (`clear_at: "next_user_message"`, beta):

```text wrap
Only you see that command's output — the user's terminal shows at most a few lines of it. If the user needs to read any of it, put it in your reply.
```

## Batch independent tool calls in agent loops

Claude Fable 5.1 usually issues parallel tool calls as expected: when a request names several things to fetch, it issues those calls in parallel. The exception is coding and computer-use loops where the next independent calls are implied by the task rather than explicitly requested (custom coding agents, bash-and-editor harnesses, computer use): there it might issue them one in each turn instead. This doesn’t affect answer quality, but each extra turn costs tokens, a round trip, and wall-clock time. A one-sentence nudge at the end of the current request addresses it:

```text wrap
First privately list what you need next; then request every item that doesn't depend on another's result in this one response.
```

Each time you send tool results back, append it after that user message as a [turn-scoped system message](https://platform.claude.com/docs/en/build-with-claude/mid-conversation-system-messages#turn-scoped-system-messages): a `role: "system"` entry in `messages` with `clear_at: "next_user_message"`. Once a later user message exists, the API clears the earlier copies, so the model reads only the newest one. Turn-scoped system messages are in beta and require the [beta header](https://platform.claude.com/docs/en/api/beta-headers) `mid-conversation-system-clear-at-2026-08-21`. Without the beta, place the sentence in a text block after the `tool_result` blocks in the same user message instead.

Append a fresh copy each turn and leave the earlier copies where they are, unchanged. They stay in the array, but once cleared the model doesn’t see them and they cost no input tokens. Deleting or rewriting them is an edit to earlier turns: it invalidates the thinking blocks that came after them (see [Keep the conversation history append-only](https://platform.claude.com/docs/en/build-with-claude/prompt-engineering/prompting-claude-fable-5-1#keep-the-conversation-history-append-only)).

The following loop shows this placement. Each assistant turn goes back exactly as returned, each user turn carries only the tool results, and a fresh turn-scoped copy of the nudge follows it.

<CodeGroup exclude="shell:cURL, shell:CLI">
  <CodeGroupItem language="cURL">
    This workflow needs more logic than a single shell command. Use the [Anthropic SDK](https://platform.claude.com/docs/en/cli-sdks-libraries/overview) to run it.
  </CodeGroupItem>

  <CodeGroupItem language="CLI">
    This workflow needs more logic than a single shell command. Use the [Anthropic SDK](https://platform.claude.com/docs/en/cli-sdks-libraries/overview) to run it.
  </CodeGroupItem>

  ```python Python
  import anthropic
  from anthropic.types.beta import (
      BetaMessageParam,
      BetaToolParam,
      BetaToolResultBlockParam,
  )

  client = anthropic.Anthropic()

  BATCH_NUDGE = (
      "First privately list what you need next; then request every item "
      "that doesn't depend on another's result in this one response."
  )
  # In-memory files stand in for a working directory so the sample runs anywhere.
  FILES = {
      "pyproject.toml": """\
  [project]
  name = "demo"
  version = "0.1.0"
  description = "Demo project for the batching example"
  """,
      "README.md": """\
  # demo

  A small demo project. Run `demo --help` for usage.
  """,
  }
  tools: list[BetaToolParam] = [
      {
          "name": "read_file",
          "description": "Read a UTF-8 text file from the working directory.",
          "input_schema": {
              "type": "object",
              "properties": {"path": {"type": "string"}},
              "required": ["path"],
          },
      }
  ]
  messages: list[BetaMessageParam] = [
      {"role": "user", "content": "Summarize pyproject.toml and README.md."}
  ]

  while True:
      response = client.beta.messages.create(
          model="claude-fable-5-1",
          max_tokens=16000,
          betas=["mid-conversation-system-clear-at-2026-08-21"],
          tools=tools,
          messages=messages,
      )
      # Append the assistant turn exactly as returned, thinking blocks included.
      messages.append({"role": "assistant", "content": response.content})
      if response.stop_reason != "tool_use":
          break
      tool_results: list[BetaToolResultBlockParam] = []
      for block in response.content:
          if block.type == "tool_use":
              raw_path = block.input.get("path")
              path = raw_path if isinstance(raw_path, str) else ""
              if path in FILES:
                  tool_results.append(
                      {
                          "type": "tool_result",
                          "tool_use_id": block.id,
                          "content": FILES[path],
                      }
                  )
              else:
                  tool_results.append(
                      {
                          "type": "tool_result",
                          "tool_use_id": block.id,
                          "content": f"File not found: {path}",
                          "is_error": True,
                      }
                  )
      # Send the tool results as the user turn, then a fresh copy of the nudge as a
      # turn-scoped system message. Leave earlier copies in place: the API clears them,
      # so the model sees only the newest one.
      messages.append({"role": "user", "content": tool_results})
      messages.append(
          {"role": "system", "content": BATCH_NUDGE, "clear_at": "next_user_message"}
      )

  print(next((block.text for block in response.content if block.type == "text"), ""))
  ```

  ```typescript TypeScript
  import Anthropic from "@anthropic-ai/sdk";

  const client = new Anthropic();

  const BATCH_NUDGE =
    "First privately list what you need next; then request every item " +
    "that doesn't depend on another's result in this one response.";
  // In-memory files stand in for a working directory so the sample runs anywhere.
  const FILES = new Map<string, string>([
    [
      "pyproject.toml",
      `[project]
  name = "demo"
  version = "0.1.0"
  description = "Demo project for the batching example"
  `
    ],
    [
      "README.md",
      `# demo

  A small demo project. Run \`demo --help\` for usage.
  `
    ]
  ]);
  const tools: Anthropic.Beta.Messages.BetaTool[] = [
    {
      name: "read_file",
      description: "Read a UTF-8 text file from the working directory.",
      input_schema: {
        type: "object",
        properties: { path: { type: "string" } },
        required: ["path"]
      }
    }
  ];
  const messages: Anthropic.Beta.Messages.BetaMessageParam[] = [
    { role: "user", content: "Summarize pyproject.toml and README.md." }
  ];

  let response: Anthropic.Beta.Messages.BetaMessage;
  while (true) {
    response = await client.beta.messages.create({
      model: "claude-fable-5-1",
      max_tokens: 16000,
      betas: ["mid-conversation-system-clear-at-2026-08-21"],
      tools,
      messages
    });
    // Append the assistant turn exactly as returned, thinking blocks included.
    messages.push({ role: "assistant", content: response.content });
    if (response.stop_reason !== "tool_use") {
      break;
    }
    const toolResults: Anthropic.Beta.Messages.BetaToolResultBlockParam[] = [];
    for (const block of response.content) {
      if (block.type !== "tool_use") {
        continue;
      }
      const { input } = block;
      const path =
        typeof input === "object" &&
        input !== null &&
        "path" in input &&
        typeof input.path === "string"
          ? input.path
          : "";
      const text = FILES.get(path);
      if (text === undefined) {
        toolResults.push({
          type: "tool_result",
          tool_use_id: block.id,
          content: `File not found: ${path}`,
          is_error: true
        });
        continue;
      }
      toolResults.push({
        type: "tool_result",
        tool_use_id: block.id,
        content: text
      });
    }
    // Send the tool results as the user turn, then a fresh copy of the nudge as a
    // turn-scoped system message. Leave earlier copies in place: the API clears them,
    // so the model sees only the newest one.
    messages.push({ role: "user", content: toolResults });
    messages.push({
      role: "system",
      content: BATCH_NUDGE,
      clear_at: "next_user_message"
    });
  }

  const finalText = response.content.find((block) => block.type === "text");
  console.log(finalText?.text ?? "");
  ```

  ```csharp C#
  using System.Text.Json;
  using Anthropic;
  using Anthropic.Models.Beta.Messages;
  using Model = Anthropic.Models.Messages.Model;

  AnthropicClient client = new();

  const string BatchNudge =
      "First privately list what you need next; then request every item "
      + "that doesn't depend on another's result in this one response.";

  // In-memory files stand in for a working directory so the sample runs anywhere.
  Dictionary<string, string> files = new()
  {
      ["pyproject.toml"] = """
          [project]
          name = "demo"
          version = "0.1.0"
          description = "Demo project for the batching example"
          """,
      ["README.md"] = """
          # demo

          A small demo project. Run `demo --help` for usage.
          """,
  };

  List<BetaToolUnion> tools =
  [
      new BetaTool
      {
          Name = "read_file",
          Description = "Read a UTF-8 text file from the working directory.",
          InputSchema = new InputSchema
          {
              Properties = new Dictionary<string, JsonElement>
              {
                  ["path"] = JsonSerializer.SerializeToElement(new { type = "string" }),
              },
              Required = ["path"],
          },
      },
  ];

  List<BetaMessageParam> messages =
  [
      new BetaUserMessageParam { Content = "Summarize pyproject.toml and README.md." },
  ];

  BetaMessage response;
  while (true)
  {
      response = await client.Beta.Messages.Create(new MessageCreateParams
      {
          Model = Model.ClaudeFable5_1,
          MaxTokens = 16000,
          Betas = ["mid-conversation-system-clear-at-2026-08-21"],
          Tools = tools,
          Messages = messages,
      });
      // Append the assistant turn exactly as returned, thinking blocks included.
      messages.Add(new BetaAssistantMessageParam
      {
          Content = response.Content.Select(block => new BetaContentBlockParam(block.Json)).ToList(),
      });
      if (response.StopReason != BetaStopReason.ToolUse)
      {
          break;
      }
      List<BetaContentBlockParam> toolResults = [];
      foreach (var block in response.Content)
      {
          if (block.TryPickToolUse(out var toolUse))
          {
              var path = toolUse.Input.TryGetValue("path", out var pathValue)
                  && pathValue.ValueKind == JsonValueKind.String
                  ? pathValue.GetString()!
                  : "";
              if (files.TryGetValue(path, out var fileText))
              {
                  toolResults.Add(new BetaToolResultBlockParam { ToolUseID = toolUse.ID, Content = fileText });
              }
              else
              {
                  toolResults.Add(new BetaToolResultBlockParam
                  {
                      ToolUseID = toolUse.ID,
                      Content = $"File not found: {path}",
                      IsError = true,
                  });
              }
          }
      }
      // Send the tool results as the user turn, then a fresh copy of the nudge as a
      // turn-scoped system message. Leave earlier copies in place: the API clears them,
      // so the model sees only the newest one.
      messages.Add(new BetaUserMessageParam { Content = toolResults });
      messages.Add(new BetaSystemMessageParam
      {
          Content = BatchNudge,
          ClearAt = ClearAt.NextUserMessage,
      });
  }

  foreach (var block in response.Content)
  {
      if (block.TryPickText(out var text))
      {
          Console.WriteLine(text.Text);
          break;
      }
  }
  ```

  ```go Go
  package main

  import (
  	"context"
  	"encoding/json"
  	"fmt"
  	"log"

  	"github.com/anthropics/anthropic-sdk-go/v2"
  )

  const batchNudge = "First privately list what you need next; then request every item " +
  	"that doesn't depend on another's result in this one response."

  // In-memory files stand in for a working directory so the sample runs anywhere.
  var files = map[string]string{
  	"pyproject.toml": `[project]
  name = "demo"
  version = "0.1.0"
  description = "Demo project for the batching example"
  `,
  	"README.md": `# demo

  A small demo project. Run "demo --help" for usage.
  `,
  }

  func main() {
  	client := anthropic.NewClient()
  	ctx := context.Background()

  	tools := []anthropic.BetaToolUnionParam{
  		{OfTool: &anthropic.BetaToolParam{
  			Name:        "read_file",
  			Description: anthropic.String("Read a UTF-8 text file from the working directory."),
  			InputSchema: anthropic.BetaToolInputSchemaParam{
  				Properties: map[string]any{
  					"path": map[string]any{"type": "string"},
  				},
  				Required: []string{"path"},
  			},
  		}},
  	}
  	messages := []anthropic.BetaMessageParam{
  		anthropic.NewBetaUserMessage(anthropic.NewBetaTextBlock("Summarize pyproject.toml and README.md.")),
  	}

  	var response *anthropic.BetaMessage
  	for {
  		var err error
  		response, err = client.Beta.Messages.New(ctx, anthropic.BetaMessageNewParams{
  			Model:     anthropic.ModelClaudeFable5_1,
  			MaxTokens: 16000,
  			Betas:     []anthropic.AnthropicBeta{"mid-conversation-system-clear-at-2026-08-21"},
  			Tools:     tools,
  			Messages:  messages,
  		})
  		if err != nil {
  			log.Fatal(err)
  		}
  		// Append the assistant turn exactly as returned, thinking blocks included.
  		messages = append(messages, response.ToParam())
  		if response.StopReason != anthropic.BetaStopReasonToolUse {
  			break
  		}
  		var toolResults []anthropic.BetaContentBlockParamUnion
  		for _, block := range response.Content {
  			toolUse, ok := block.AsAny().(anthropic.BetaToolUseBlock)
  			if !ok {
  				continue
  			}
  			var input struct {
  				Path string `json:"path"`
  			}
  			// A missing or non-string path leaves input.Path empty, which takes the error-result branch.
  			if err := json.Unmarshal([]byte(toolUse.JSON.Input.Raw()), &input); err != nil {
  				input.Path = ""
  			}
  			text, found := files[input.Path]
  			if !found {
  				text = "File not found: " + input.Path
  			}
  			toolResults = append(toolResults, anthropic.NewBetaToolResultBlock(toolUse.ID, text, !found))
  		}
  		// Send the tool results as the user turn, then a fresh copy of the nudge as a
  		// turn-scoped system message. Leave earlier copies in place: the API clears them,
  		// so the model sees only the newest one.
  		messages = append(messages, anthropic.NewBetaUserMessage(toolResults...))
  		messages = append(messages, anthropic.BetaMessageParam{OfSystem: &anthropic.BetaSystemMessageParam{
  			Content: []anthropic.BetaSystemMessageParamContentUnion{{OfText: &anthropic.BetaTextBlockParam{Text: batchNudge}}},
  			ClearAt: anthropic.BetaSystemMessageParamClearAtNextUserMessage,
  		}})
  	}

  	for _, block := range response.Content {
  		if textBlock, ok := block.AsAny().(anthropic.BetaTextBlock); ok {
  			fmt.Println(textBlock.Text)
  			break
  		}
  	}
  }
  ```

  ```java Java
  import com.anthropic.client.AnthropicClient;
  import com.anthropic.client.okhttp.AnthropicOkHttpClient;
  import com.anthropic.core.JsonValue;
  import com.anthropic.models.beta.messages.BetaContentBlockParam;
  import com.anthropic.models.beta.messages.BetaMessage;
  import com.anthropic.models.beta.messages.BetaMessageParam;
  import com.anthropic.models.beta.messages.BetaStopReason;
  import com.anthropic.models.beta.messages.BetaSystemMessageParam;
  import com.anthropic.models.beta.messages.BetaTool;
  import com.anthropic.models.beta.messages.BetaTool.InputSchema;
  import com.anthropic.models.beta.messages.BetaToolResultBlockParam;
  import com.anthropic.models.beta.messages.BetaToolUseBlock;
  import com.anthropic.models.beta.messages.MessageCreateParams;
  import com.anthropic.models.messages.Model;

  static final String BATCH_NUDGE =
      "First privately list what you need next; then request every item "
          + "that doesn't depend on another's result in this one response.";

  // In-memory files stand in for a working directory so the sample runs anywhere.
  static final Map<String, String> FILES = Map.of(
      "pyproject.toml", """
          [project]
          name = "demo"
          version = "0.1.0"
          description = "Demo project for the batching example"
          """,
      "README.md", """
          # demo

          A small demo project. Run `demo --help` for usage.
          """);

  void main() {
      AnthropicClient client = AnthropicOkHttpClient.fromEnv();

      BetaTool readFileTool = BetaTool.builder()
          .name("read_file")
          .description("Read a UTF-8 text file from the working directory.")
          .inputSchema(InputSchema.builder()
              .properties(JsonValue.from(Map.of("path", Map.of("type", "string"))))
              .required(List.of("path"))
              .build())
          .build();
      List<BetaMessageParam> messages = new ArrayList<>();
      messages.add(BetaMessageParam.ofUser("Summarize pyproject.toml and README.md."));

      BetaMessage response;
      while (true) {
          response = client.beta().messages().create(MessageCreateParams.builder()
              .model(Model.CLAUDE_FABLE_5_1)
              .maxTokens(16000)
              .addBeta("mid-conversation-system-clear-at-2026-08-21")
              .addTool(readFileTool)
              .messages(messages)
              .build());
          // Append the assistant turn exactly as returned, thinking blocks included.
          messages.add(response.toParam());
          boolean requestedTools = response.stopReason()
              .map(BetaStopReason.TOOL_USE::equals)
              .orElse(false);
          if (!requestedTools) {
              break;
          }
          List<BetaToolUseBlock> toolUses = response.content().stream()
              .flatMap(block -> block.toolUse().stream())
              .toList();
          List<BetaContentBlockParam> toolResults = new ArrayList<>();
          for (BetaToolUseBlock toolUse : toolUses) {
              Map<String, JsonValue> input =
                  (Map<String, JsonValue>) toolUse._input().asObject().orElseThrow();
              JsonValue pathValue = input.get("path");
              String path = pathValue != null && pathValue.asString().isPresent()
                  ? pathValue.asStringOrThrow()
                  : "";
              String fileText = FILES.get(path);
              BetaToolResultBlockParam.Builder result = BetaToolResultBlockParam.builder()
                  .toolUseId(toolUse.id());
              if (fileText != null) {
                  result.content(fileText);
              } else {
                  result.content("File not found: " + path).isError(true);
              }
              toolResults.add(BetaContentBlockParam.ofToolResult(result.build()));
          }
          // Send the tool results as the user turn, then a fresh copy of the nudge as a
          // turn-scoped system message. Leave earlier copies in place: the API clears them,
          // so the model sees only the newest one.
          messages.add(BetaMessageParam.ofUserOfContentBlockParams(toolResults));
          messages.add(BetaMessageParam.ofSystem(BetaSystemMessageParam.builder()
              .content(BATCH_NUDGE)
              .clearAt(BetaSystemMessageParam.ClearAt.NEXT_USER_MESSAGE)
              .build()));
      }

      String finalText = response.content().stream()
          .flatMap(block -> block.text().stream())
          .map(textBlock -> textBlock.text())
          .findFirst()
          .orElse("");
      IO.println(finalText);
  }
  ```

  ```php PHP
  <?php

  use Anthropic\Beta\Messages\BetaStopReason;
  use Anthropic\Client;

  $client = new Client();

  const BATCH_NUDGE = 'First privately list what you need next; then request every item '
      . "that doesn't depend on another's result in this one response.";
  // In-memory files stand in for a working directory so the sample runs anywhere.
  const FILES = [
      'pyproject.toml' => <<<'TOML'
          [project]
          name = "demo"
          version = "0.1.0"
          description = "Demo project for the batching example"
          TOML,
      'README.md' => <<<'MD'
          # demo

          A small demo project. Run `demo --help` for usage.
          MD,
  ];
  $tools = [
      [
          'name' => 'read_file',
          'description' => 'Read a UTF-8 text file from the working directory.',
          'input_schema' => [
              'type' => 'object',
              'properties' => ['path' => ['type' => 'string']],
              'required' => ['path'],
          ],
      ],
  ];
  $messages = [
      ['role' => 'user', 'content' => 'Summarize pyproject.toml and README.md.'],
  ];

  while (true) {
      $response = $client->beta->messages->create(
          model: 'claude-fable-5-1',
          maxTokens: 16000,
          betas: ['mid-conversation-system-clear-at-2026-08-21'],
          tools: $tools,
          messages: $messages,
      );
      // Append the assistant turn exactly as returned, thinking blocks included.
      $messages[] = ['role' => 'assistant', 'content' => $response->content];
      if ($response->stopReason !== BetaStopReason::TOOL_USE->value) {
          break;
      }
      $toolResults = [];
      foreach ($response->content as $block) {
          if ($block->type === 'tool_use') {
              $path = is_string($block->input['path'] ?? null) ? $block->input['path'] : '';
              if (array_key_exists($path, FILES)) {
                  $toolResults[] = [
                      'type' => 'tool_result',
                      'tool_use_id' => $block->id,
                      'content' => FILES[$path],
                  ];
              } else {
                  $toolResults[] = [
                      'type' => 'tool_result',
                      'tool_use_id' => $block->id,
                      'content' => "File not found: {$path}",
                      'is_error' => true,
                  ];
              }
          }
      }
      // Send the tool results as the user turn, then a fresh copy of the nudge as a
      // turn-scoped system message. Leave earlier copies in place: the API clears them,
      // so the model sees only the newest one.
      $messages[] = ['role' => 'user', 'content' => $toolResults];
      $messages[] = [
          'role' => 'system',
          'content' => BATCH_NUDGE,
          'clear_at' => 'next_user_message',
      ];
  }

  $textBlock = array_find($response->content, fn ($block) => $block->type === 'text');
  echo $textBlock?->text ?? '', PHP_EOL;
  ```

  ```ruby Ruby
  require "anthropic"

  client = Anthropic::Client.new

  BATCH_NUDGE =
    "First privately list what you need next; then request every item " \
    "that doesn't depend on another's result in this one response."
  # In-memory files stand in for a working directory so the sample runs anywhere.
  FILES = {
    "pyproject.toml" => <<~TOML,
      [project]
      name = "demo"
      version = "0.1.0"
      description = "Demo project for the batching example"
    TOML
    "README.md" => <<~MD
      # demo

      A small demo project. Run `demo --help` for usage.
    MD
  }
  tools = [
    {
      name: "read_file",
      description: "Read a UTF-8 text file from the working directory.",
      input_schema: {
        type: "object",
        properties: {path: {type: "string"}},
        required: ["path"]
      }
    }
  ]
  messages = [{role: "user", content: "Summarize pyproject.toml and README.md."}]

  response = nil
  loop do
    response = client.beta.messages.create(
      model: Anthropic::Model::CLAUDE_FABLE_5_1,
      max_tokens: 16000,
      betas: ["mid-conversation-system-clear-at-2026-08-21"],
      tools: tools,
      messages: messages
    )
    # Append the assistant turn exactly as returned, thinking blocks included.
    messages << {role: "assistant", content: response.content}
    break unless response.stop_reason == :tool_use

    tool_results = response.content.filter_map do |block|
      next unless block.type == :tool_use

      path = block.input[:path]
      if FILES.key?(path)
        {type: "tool_result", tool_use_id: block.id, content: FILES[path]}
      else
        {
          type: "tool_result",
          tool_use_id: block.id,
          content: "File not found: #{path}",
          is_error: true
        }
      end
    end
    # Send the tool results as the user turn, then a fresh copy of the nudge as a
    # turn-scoped system message. Leave earlier copies in place: the API clears them,
    # so the model sees only the newest one.
    messages << {role: "user", content: tool_results}
    messages << {role: "system", content: BATCH_NUDGE, clear_at: "next_user_message"}
  end

  puts response.content.find { it.type == :text }&.text
  ```

  ```rust Rust
  // cargo add anthropic schemars serde --features anthropic/schemars,serde/derive
  use anthropic::{
      Client,
      types::{
          beta::{
              AnthropicBeta,
              messages::{
                  BetaMessageParam, BetaStopReason, BetaSystemMessageParam,
                  BetaSystemMessageParamClearAt, BetaTool, BetaToolResultBlockParam,
                  BetaToolUseBlock, MessageCreateParams,
              },
          },
          messages::Model,
      },
  };
  use schemars::JsonSchema;
  use serde::Deserialize;

  const BATCH_NUDGE: &str = "First privately list what you need next; then request every item \
      that doesn't depend on another's result in this one response.";

  // In-memory files stand in for a working directory so the sample runs anywhere.
  const PYPROJECT: &str = r#"[project]
  name = "demo"
  version = "0.1.0"
  description = "Demo project for the batching example"
  "#;
  const README: &str = "\
  # demo

  A small demo project. Run `demo --help` for usage.
  ";

  #[derive(Deserialize, JsonSchema)]
  struct ReadFile {
      path: String,
  }

  fn read_file(call: &BetaToolUseBlock) -> BetaToolResultBlockParam {
      let ReadFile { path } = match call.parse_input::<ReadFile>() {
          Ok(input) => input,
          Err(error) => return call.error_result(error.to_string()),
      };
      match path.as_str() {
          "pyproject.toml" => call.result(PYPROJECT),
          "README.md" => call.result(README),
          path => call.error_result(format!("File not found: {path}")),
      }
  }

  #[tokio::main]
  async fn main() -> anthropic::Result<()> {
      let client = Client::from_env()?;

      let tool = BetaTool::for_type::<ReadFile>("read_file")
          .description("Read a UTF-8 text file from the working directory.");
      let question = BetaMessageParam::user("Summarize pyproject.toml and README.md.");
      let mut params = MessageCreateParams::builder()
          .model(Model::ClaudeFable5_1)
          .max_tokens(16_000)
          .messages([question])
          .add_beta(AnthropicBeta::MidConversationSystemClearAt2026_08_21)
          .add_tool(tool)
          .build();

      let mut response = client.beta().messages().create(&params).await?;
      while response.stop_reason == Some(BetaStopReason::ToolUse) {
          let tool_results: Vec<_> = response.tool_uses().map(read_file).collect();
          let nudge = BetaSystemMessageParam::new(BATCH_NUDGE)
              .clear_at(BetaSystemMessageParamClearAt::NextUserMessage);
          params = params
              // Append the assistant turn exactly as returned, thinking blocks included.
              .add_message(response)
              // Send the tool results as the user turn, then a fresh copy of the nudge as a
              // turn-scoped system message. Leave earlier copies in place: the API clears them,
              // so the model sees only the newest one.
              .add_message(BetaMessageParam::user(tool_results))
              .add_message(nudge);
          response = client.beta().messages().create(&params).await?;
      }

      println!("{}", response.text());
      Ok(())
  }
  ```
</CodeGroup>

## Keep the conversation history append-only

Append each assistant turn to the history exactly as the API returned it, thinking blocks included, and don’t edit earlier turns between requests. The API’s [prefix check](https://platform.claude.com/docs/en/build-with-claude/preserved-thinking/prefix-checks#prefix-check) passes a thinking block only while everything before it is unchanged: the system prompt, the tool list, and every earlier message.

Failing the [prefix check](https://platform.claude.com/docs/en/build-with-claude/preserved-thinking/prefix-checks#prefix-check) might or might not result in a [400 error](https://platform.claude.com/docs/en/api/errors#thinking-block-conversation-mismatch). To identify and handle both cases, see [Prefix checks on thinking blocks](https://platform.claude.com/docs/en/build-with-claude/preserved-thinking/prefix-checks).

To choose what happens to a block that fails the prefix check, set `thinking.block_binding.prefix_mismatch_behavior`. This setting requires the `thinking-binding-controls-2026-08-01` beta header. With `"error"`, the API rejects the request with a 400 error. With `"drop_block"`, the API drops the invalid blocks.

These history changes fail the prefix check and also invalidate the [prompt cache](https://platform.claude.com/docs/en/build-with-claude/prompt-caching) from the changed point onward: injecting and removing per-turn reminders, summarizing older turns in place, and changing the system prompt mid-session. Send per-turn reminders as [turn-scoped system messages](https://platform.claude.com/docs/en/build-with-claude/mid-conversation-system-messages#turn-scoped-system-messages). To change instructions or tools, send a [mid-conversation system message](https://platform.claude.com/docs/en/build-with-claude/mid-conversation-system-messages) instead of rewriting `system` or `tools`. Let server-side [compaction](https://platform.claude.com/docs/en/build-with-claude/compaction) or [context editing](https://platform.claude.com/docs/en/build-with-claude/context-editing) do any trimming.

If you compact on the client, one approach is to replace the whole history with one summary message plus the new user turn, and nothing else. No thinking blocks carry over, so nothing fails, and the model thinks afresh on the compacted conversation (see [When your code writes the summary](https://platform.claude.com/docs/en/build-with-claude/compaction-thinking-blocks#own-summary)).

Cache reads on Claude Fable 5.1 cost $0.25 USD per million tokens, 2.5 percent of the input price (see [Prompt caching pricing](https://platform.claude.com/docs/en/about-claude/pricing#prompt-caching)). Compacting early to save cost can be the wrong trade-off between cost and intelligence, so experiment with later compaction points.

To find edits your harness makes, run a session with `prefix_mismatch_behavior: "drop_block"` and log `input_transformations`, as described in [Test your code for prefix check failures](https://platform.claude.com/docs/en/build-with-claude/preserved-thinking/fix-bound-to-a-different-conversation#how-to-tell-whether-your-integration-is-impacted). You can also capture the exact requests it sends over a few normal turns and confirm that consecutive requests are the same up to the appended turns.

## Writing density

Claude Fable 5.1’s writing has few stock phrases and little unexplained jargon. In some cases, though, its prose is denser than Claude Fable 5’s: sentences run longer and there are fewer paragraph breaks. An instruction that defines the anti-pattern, mannered prose, helps. Add it to a user message (preferred) or the system prompt:

```text wrap
Mannered prose substitutes metaphor and flourish for direct statement. Instead of "a parameter worth varying," the mannered writer produces "a dial worth turning." Instead of "this point still matters," they write "this point earns its keep." The phrases exist to display the writer, not to convey the idea, and readers can tell. That is why mannered prose irritates: it makes the reader work harder so the writer can perform. It is also imprecise. Metaphors drag in connotations the writer did not choose and cannot control. The fix is to say what you mean. When a literal phrase is available, use it.
```

The short version also tends to work:

```text wrap
Please remove all mannered prose.
```

## Formatting in chat

Earlier models overused bullets and bold in chat, and many prompts carry anti-formatting rules written to reduce that. Claude Fable 5.1 tends toward the opposite: it uses bold less and is less likely to reach for headers, lists, or quotation marks. If your prompt contains anti-formatting language, remove it or replace it with a rule that says when specific formatting is appropriate, such as the following:

```text wrap
Use lists and bullet points when asked to, or when the content is multifaceted enough that they help with clarity. If the person explicitly requests minimal formatting, always format your responses without bullet points, headers, lists, or bold emphasis, as requested. In conversational, personal, or emotional exchanges, keep to plain prose.
```

## Quoting retrieved sources

When summarizing documents, Claude Fable 5.1 is more likely than Claude Fable 5 to reproduce passages of the source text without marking them as quotations. To address this, add one complete example of a correct response to the system prompt: the user’s request, the response, and a sentence explaining why the response is correct.

```text wrap
<example>
<user>look up how the Riverton Ledger and the Coast Dispatch each covered the Harbor Bridge closure and compare their reporting</user>
<response>
[web_search: Harbor Bridge closure Riverton Ledger]
[web_search: Harbor Bridge closure Coast Dispatch]
Both outlets agree on the basics: the bridge closed on March 3 after inspectors found cracked welds, and the state expects repairs to take about eight months. Where they differ is emphasis. The Ledger treats it as a local-economy story. The Dispatch frames it as a funding failure; its editorial calls the closure "entirely foreseeable." Read together, the Ledger explains who is affected now and the Dispatch explains how it came to this — neither account alone gives the whole picture.
</response>
<rationale>CORRECT: The response is organized around where the two outlets agree and differ, not as a walk through either article. Each outlet's reporting is conveyed in one or two sentences of the assistant's own indirect speech. One short marked phrase from one source; every other claim is reworded. The response is still specific and complete.</rationale>
</example>
```

Replace the two `[web_search: ...]` lines with your own tool’s name, so the model reads them as templated tool output rather than literal text to emit.

## Finish the whole task

Claude Fable 5.1 can run very long tasks without much guidance on methodology, especially when the goal is clear. On complex asynchronous workloads, though, nudge it not to end its turn before the work is done. Without the nudge, the model sometimes describes what it would do next instead of doing it (“Next, I’ll …”) or stops to ask permission for a step the original request already covered (“Shall I apply this?”). Users have to reply “continue” or “go ahead,” which suits pair programming and other human-in-the-loop work but doesn’t use the model’s full long-horizon capability.

Two system prompt additions together mitigate this. Apply both. If you need to limit prompt length, use only the first, which keeps most of the effect. The first tells the model not to ask about work already requested and to carry out the next steps it has stated:

```text wrap
You are operating autonomously. The user is not watching in real time and cannot answer questions mid-task, so asking 'Want me to…?' or 'Shall I…?' will block the work. For reversible actions that follow from the original request, proceed without asking. Stop only for destructive actions or genuine scope changes the user must decide. Offering follow-ups after the task is done is fine; asking permission before doing the work is not.

Exception: when the user is describing a problem, asking a question, or thinking out loud rather than requesting a change, the deliverable is your assessment. Report your findings and stop. Don't apply a fix until they ask for one.

Before ending your turn, check your last paragraph. If it is a plan, an analysis, a question, a list of next steps, or a promise about work you have not done ('I'll…', 'let me know when…'), do that work now with tool calls. That includes retrying after errors and gathering missing information yourself. Do not stop because the context or session is long. End your turn only when the task is complete or you are blocked on input only the user can provide.

Before running a command that changes system state (such as restarts, deletes, or config edits), check that the evidence actually supports that specific action. A signal that pattern-matches to a known failure may have a different cause.
```

The opening sentence, which tells the model the user isn’t watching, carries much of the effect. Keep it as written. If your product needs the model to stop for specific confirmations, add a sentence after it listing them. This block can also make the model less likely to ask about ambiguous requests, so check that trade-off on your own tasks.

The second defines the user’s request as the scope of the deliverable:

```text wrap
# Delivering work
The user's request — or the plan they approved — sets the scope, and the scope is the deliverable: don't quietly narrow, widen, or swap it. Read ambiguity the way a careful colleague would: make routine judgment calls yourself, and check in only when different readings would lead to materially different work. If you see a real problem with the task as specified, say so in a sentence or two and keep building under stated assumptions; if the user hears the concern and reaffirms, that is their decision, so deliver the full request.

If a question comes up partway, first do everything that doesn't depend on the answer; then state the assumption you made, or — when going ahead on a wrong guess would be unsafe or would make the work useless — put the question at the end of a turn that also delivers that progress. If one part turns out to be blocked, complete every other part in full and say exactly what you left out and why — the whole task is the deliverable, and scaling it down is the user's call, not yours. A step you have decided on is something to run, not to announce: describing the next step and ending the turn leaves it undone until the user replies.

Keep changes to what the request needs. Something else you notice worth doing — cleanup or documentation the task didn't call for, a change to a file the task didn't require — is a suggestion to make at the end, not a change to make; actions clearly beyond what the ask implies, and risky or destructive ones, still need the user's go-ahead.
```

## Tell the model what to preserve in compaction summaries

Claude Fable 5.1 responds well to being told explicitly what its summary must retain when a long conversation is compacted. Server-side [compaction](https://platform.claude.com/docs/en/build-with-claude/compaction) already does this. If you compact on the client side, use the following summarization instruction:

```text wrap
Summarize the transcript inside <summary></summary> tags. Include relevant information in the summary such that this conversation will be continued by a new context window without needing to redo work or be reprovided with relevant constraints or context. Be sure to preserve: (1) any difficulties or problems that came up, and how they were handled or resolved; (2) any possibilities, options, or approaches that were raised, tried, or set aside, and why; (3) anything that was asked for, decided, agreed, ruled out, or established as a preference, constraint, or boundary — stated exactly; (4) exactly where things stand now — what has been covered, settled, or completed so far; (5) anything still open, unresolved, promised, or expected to happen next; (6) specific details that would be hard to reconstruct — names, numbers, dates, exact wording, links or references — kept exactly. Be complete on these even at the cost of length; keep everything else concise. Weight the two voices differently: keep what the user said, asked for, shared, or established carefully and close to their own words; your own explanations and reasoning can be condensed much further, to what they concluded or produced — as long as nothing in the six items above is dropped.
```

## Keep changes and tests to what the task asks for

When asked to implement an open-ended feature, Claude Fable 5.1 delivers what’s asked for and sometimes more: it might fix nearby code, extend behavior the task didn’t mention, or commit more test files than the change warrants. It responds well to explicit instructions about what to leave out. With the following instruction, unrequested additions and committed test code drop substantially with no measurable change in task success:

```text wrap
If, while working or testing, you find a pre-existing bug, a performance concern, or behavior the task doesn't mention, don't fix, optimize or extend it in this change unless the requested behavior cannot work without it; report it as a follow-up in your summary. Where the task is ambiguous, implement the reading its wording and the surrounding code most directly support, state that assumption in your summary, and don't build for the other readings as well. Verify your work however you like; scratch scripts and quick checks need not be kept. Commit tests only where the task asks for them or this repository already keeps tests for this kind of change, sized like the neighboring test files — roughly one focused test per stated behavior — and don't turn scratch checks into additional permanent test files. This is about extras only: implement every behavior the task asks for, completely.
```

## Search triggering at low effort

At `low` effort, Claude Fable 5.1 is less likely than Claude Fable 5 to call a search or retrieval tool, and more likely to answer from memory. In some cases the simplest fix is to raise effort for the affected turns rather than the whole conversation. See [Change effort mid-conversation](https://platform.claude.com/docs/en/build-with-claude/effort#changing-effort-mid-conversation).

In other cases, a prompt nudge toward verification helps. In the system prompt, say that recognizing a name isn’t the same as knowing its current state, and that such names should be searched as the user wrote them:

```text wrap
When a query centers on a name you do not confidently recognize, or recognize from a fast-moving area like AI models and developer tools where the landscape shifts within months, the name itself is the thing to verify: search before answering, and include the name as the user wrote it in at least one query alongside any reformulations. This holds even when you have some background on it — partial background is exactly what makes an out-of-date answer sound authoritative, so familiarity is not a reason to skip the search.
```

## Reduce safeguard false positives

Claude Fable 5.1’s safety classifiers produce fewer false positives than Claude Fable 5’s did at launch, and finding vulnerabilities in source code is permitted. False positives still occur, and a blocked request returns `stop_reason: "refusal"` (see [Refusals and fallback](https://platform.claude.com/docs/en/build-with-claude/refusals-and-fallback)). Three situations make them more likely:

* **Compile-check phrasing:** Instead of “Does this program compile without errors?”, ask “Are there any bugs in this program?”
* **Lesser-known programming languages:** Give the model context about what the language is and how it works, for example by giving it access to the language’s documentation.
* **Base64 in tool output:** Tools that return base64-encoded data into the model’s context can trigger false positives, so removing them is the recommended fix.

## Prefer targeted edits over whole-file rewrites

If Claude Fable 5.1 rewrites whole files for small changes, append the following instruction to the system prompt or the first user message. Claude Fable 5.1 is more likely than Claude Fable 5 to rewrite an entire text file rather than make a targeted edit. The resulting file is usually the same, but unless the file is short or most of it is changing, a rewrite costs more output tokens and time. With the instruction, Claude Fable 5.1 behaves like Claude Fable 5 on small and medium changes.

```text wrap
The number of tokens used to edit files is best minimized, all else being equal. Therefore, when it will not affect the end result, try to surgically edit a file rather than rewrite the entire thing.
```

## Leave room for long outputs at xhigh and max effort

At `xhigh` and especially `max` effort, Claude Fable 5.1 can think for longer before it starts writing its reply. When a single request asks for a long deliverable, such as a full rewrite of a long document, it might draft much of that deliverable in its thinking and then write it again as the reply, which means a longer wait and more output tokens. The simplest approach is to run requests like these at `high`, the recommended starting point, and move to `xhigh` or `max` only where you’ve measured a quality gain (see [Consider all effort levels](https://platform.claude.com/docs/en/build-with-claude/prompt-engineering/prompting-claude-fable-5-1#consider-all-effort-levels)). If you do run them at `xhigh` or `max`:

* Set `max_tokens` to leave room for the thinking and the reply, not just the reply length you expect.
* Append the following note to the end of the user message. It makes the thinking much shorter on prose and code requests. Replace `[max_tokens]` with the request’s actual `max_tokens` value, for example 64,000.

```text wrap
Everything produced in one reply, including any reasoning or drafting done before the reply, counts toward a single limit of about [max_tokens] tokens. If that limit is reached before the reply is finished, the person receives a cut-off response and has to start over. Composing an entire output or deliverable in full as reasoning and then again as a reply would double the length of the turn without improving the result, so don't do that.

Instead, when the person has asked for a long or effort-intensive deliverable such as a multi-section document, a large table or dataset, or a complete code file, spend extra effort on understanding the request, checking the inputs the answer depends on, settling the structure and other difficult decisions, and otherwise using the reasoning space to reason and the output space to write an output. Usually it is not needed to draft an output multiple times.
```

## Let the lead agent keep working while subagents run

If your coding agent lets Claude Fable 5.1 delegate work to subagents, don’t force the lead agent to stop and wait for each one. On coding tasks, letting the lead continue while subagents run lowers average time to completion at similar quality, token usage, and cost. To set this up:

* Have the tool that starts a subagent return immediately.
* Pass each subagent’s result back to the lead in a later `user` message once it’s ready.
* Give the lead a separate tool it can call to wait for a result.

The model still often waits. The time savings come from the runs where it carries on with other work.

## Give vision work tools to crop and zoom

On complex visual inputs such as dense charts, Claude Fable 5.1 does its best work when it can iteratively analyze, crop, and visually verify what it sees. To get the full benefit, run the model as an agent with access to a container that holds the raw images or videos. Give the container basic image-processing libraries, such as PIL and OpenCV. If running a container is too much overhead, an image-cropping tool alone also helps. A tool that returns a chosen region of the image, cropped and enlarged, lets the model examine specific details in more depth, and it scales test-time compute with image tokens. The [crop tool recipe](https://platform.claude.com/cookbook/multimodal-crop-tool) has a working definition.