---
title: Prompting Claude Fable 5.2
url: https://platform.claude.com/docs/en/build-with-claude/prompt-engineering/prompting-claude-fable-5-2
description: "Prompting patterns specific to Claude Fable 5.2 and Claude Mythos 5.2: effort, early stopping, approvals, code ownership, progress updates, subagents, caution that builds up, prompts and harnesses designed for earlier models, final reports, and refusals."
---

This guide covers the prompting patterns specific to Claude Fable 5.2. For the model’s capabilities and API changes, see [What’s new in Claude Fable 5.2](https://platform.claude.com/docs/en/models/fable-5-2/whats-new-fable-5-2) and the [Claude Fable 5.2 and Claude Mythos 5.2 migration guide](https://platform.claude.com/docs/en/models/fable-5-2/migration-guide). For techniques that apply across all current Claude models, see [Prompting best practices](https://platform.claude.com/docs/en/build-with-claude/prompt-engineering/claude-prompting-best-practices).

Claude Fable 5.2 behaves differently from earlier models in several ways. Start with the section that matches what you observe:

* Unsure which effort level to run, or easy requests start slowly: [Calibrate effort](https://platform.claude.com/docs/en/build-with-claude/prompt-engineering/prompting-claude-fable-5-2#calibrate-effort)
* A turn ends before the work is done: [Finish the whole task](https://platform.claude.com/docs/en/build-with-claude/prompt-engineering/prompting-claude-fable-5-2#finish-the-whole-task)
* A coding agent copies existing code, or reports problems and leaves them: [Say who owns the code](https://platform.claude.com/docs/en/build-with-claude/prompt-engineering/prompting-claude-fable-5-2#say-who-owns-the-code)
* Long agentic turns look silent: [Keep users informed during long turns](https://platform.claude.com/docs/en/build-with-claude/prompt-engineering/prompting-claude-fable-5-2#keep-users-informed-during-long-turns)
* Agent sessions start more subagents than the task needs: [Set expectations for subagents](https://platform.claude.com/docs/en/build-with-claude/prompt-engineering/prompting-claude-fable-5-2#set-expectations-for-subagents)
* Agents ask for approvals they don’t need, or hold routine work: [Keep caution from piling up](https://platform.claude.com/docs/en/build-with-claude/prompt-engineering/prompting-claude-fable-5-2#keep-caution-from-piling-up)
* Your system prompt, skills, or harness was written for Claude Fable 5.1 or Claude Opus 5.5: [Review prompts and harnesses designed for earlier models](https://platform.claude.com/docs/en/build-with-claude/prompt-engineering/prompting-claude-fable-5-2#review-instructions-written-for-earlier-models)
* Your users read final reports or handoffs after long tasks: [Make reports easy to follow](https://platform.claude.com/docs/en/build-with-claude/prompt-engineering/prompting-claude-fable-5-2#make-reports-easy-to-follow)
* Requests return `stop_reason: "refusal"`: [Safeguard refusals](https://platform.claude.com/docs/en/build-with-claude/prompt-engineering/prompting-claude-fable-5-2#safeguard-refusals)

<Note>
  For the order in which to apply this guidance when you migrate, see [Where to start](https://platform.claude.com/docs/en/build-with-claude/prompt-engineering/prompting-claude-fable-5-2#where-to-start).

  Several sections on this page suggest text to add to your system prompt or changes to a tool description. Some also suggest lines to remove from the system prompt or from the notes and rules your agents carry. Make these changes in new conversations only. On Claude Fable 5.2, a request that fails the [prefix check](https://platform.claude.com/docs/en/build-with-claude/preserved-thinking/prefix-checks#prefix-check) gets a [400 error](https://platform.claude.com/docs/en/api/errors#thinking-block-conversation-mismatch). If you resume a stored conversation after you change `system`, `tools`, or an earlier message, the request can fail the prefix check. To change instructions partway through a conversation, [put them in the newest turn](https://platform.claude.com/docs/en/build-with-claude/preserved-thinking/change-tools-or-instructions#changing-context). Where [mid-conversation system messages](https://platform.claude.com/docs/en/build-with-claude/mid-conversation-system-messages) are available, you can instead [append a system message to the conversation](https://platform.claude.com/docs/en/build-with-claude/preserved-thinking/change-tools-or-instructions#new-instructions).
</Note>

## Calibrate effort

With Claude Fable 5.2, the [effort](https://platform.claude.com/docs/en/build-with-claude/effort) level sets how much the model thinks, how many tool calls it makes, how long a turn takes, and how many tokens it uses. Tune the effort level alongside your prompt.

Start at `high`, the default for Claude Fable 5.2 on the Claude API. Depending on the use case, you might move effort up or down, testing against your own evals. Effort levels rank the same way across Claude models, but the amount of thinking at each level can differ. So, rerun your effort sweep rather than carrying over a setting you tuned on Claude Fable 5.1 or Claude Opus 5.5.

* `low` suits quick back-and-forth, well-specified tasks, and high-volume workloads (intelligent and fast subagents, for example). On coding evaluations, Claude Fable 5.2 performs better than past models at `low` effort. In Anthropic’s testing, it scored close to what Claude Fable 5.1 did at higher effort.
* `medium` suits interactive coding, chat, and everyday knowledge work.
* `high` suits hard coding, research, agentic work, and long unattended runs. Turns take noticeably longer to finish than at `medium`.
* `xhigh` is for your hardest long-running coding and agentic work where you’ve measured a gain. It raised scores slightly on Anthropic’s internal coding evaluations and used many more tokens.
* `max` is for measuring the model’s ceiling or for the rare task where time and tokens don’t matter. It is most reasonable to use `max` for open-ended problems such as scientific discovery and mathematics. Turns are slow and use many more tokens than at `xhigh`.

You get most of the capability gain when using `high` effort. The step from `medium` to `high` raised scores on most of the coding and knowledge-work evaluations that Anthropic tracks. That step also uses more tokens and more time, so move down to `medium` wherever your evals hold. Above `high`, gains are uneven and task-dependent.

For agentic work at `low` or `medium`, add the text in [Finish the whole task](https://platform.claude.com/docs/en/build-with-claude/prompt-engineering/prompting-claude-fable-5-2#finish-the-whole-task). The model is more likely to stop early at lower effort levels.

At `high` and above, the model thinks before almost every reply, including a reply to a greeting. If you find basic requests taking a while or costing you more, use a lower effort for those turns. In Anthropic’s testing, an instruction to answer directly without deliberating didn’t stop the model from thinking at `medium` and above.

Effort has little effect on the length of assistant turn responses. Use prompting to change the length and tone of replies.

You can also mix levels in one workflow. For example, you might plan and iterate with the model at `medium`, then raise effort for the long, unattended part. To change levels within a conversation and keep the prompt cache, use [Per-message effort](https://platform.claude.com/docs/en/build-with-claude/effort-per-message) (beta, `mid-conversation-output-config-2026-07-01` header). That page lists the platforms where it’s available. A change holds until another one replaces it. Where per-message effort isn’t available, set a new top-level `effort` value on the next request, which can invalidate the cached messages.

## Finish the whole task

On long, multistep tasks, Claude Fable 5.2 sometimes ends a turn before the work is done. It might end the turn by listing what’s left to be done, offering to continue, or stopping at an ordinary obstacle such as a timeout. This happens more often at `low` and `medium` effort.

If you see these stops in your agent, add text like this to your system prompt:

```text wrap
# Finishing work
Please avoid stopping while you still owe work the user asked for. Be persistent and do not stop unless needed.

While status notes are welcome, as is clarifying with the user on open decisions, carry on with work that does not depend on the user's answer without unnecessary stops.

If you notice yourself inviting the user to redirect you or offering to wait, instead proceed on the next part of the task. You may meet ordinary obstacles like errors, timeouts, locked files, empty results or failing tools. Diagnose them first, and when they are not real blockers, work through them with the access you have (wait and retry, fix the request, use another tool or source) rather than stopping unnecessarily.

If someone clearly decided something is a hard blocker, such as a file marked not to be touched, access that was intentionally withheld, or a safety guardrail, leave it alone, say plainly what you found, and look for another safe way to finish the task. Stopping before the task is complete is very rarely merited, as in when the task can't move forward without user input, or where the blocker is deliberate and should not be worked past. This does not override the need for confirmation on risky or destructive actions.
```

This prompt tells Claude that ordinary obstacles, such as errors, timeouts, and failing tools, should be diagnosed and worked through. Deliberate blockers, such as a file marked not to be touched, are to be left alone and reported. Treat this as a starting point and adapt the prompt further for your use case.

In testing, Anthropic replayed recorded sessions from an agentic coding product at `medium`. With a version of this text, about half as many sessions ended with unfinished work that could have been continued. It removed most endings that ask permission or offer to continue, but not endings that list what remains and then stop. Output tokens rose by about 30 percent.

Because the model asks less often with this text, keep your own confirmation step for risky or irreversible actions.

### Approvals

When you ask the model to keep going, say exactly what you want rather than sending a simple “continue.” For example, reply “Yes, run the migration on the staging database” where you might have sent a “go” or a thumbs-up.

If you also write approval rules into your system prompt, be specific about the actions you want double-checked. In Anthropic’s testing on simulated tasks where nobody was there to approve, a rule that listed “sending messages to people outside this conversation” among the steps that need approval led the model to hold back about half of its routine requests to colleagues and other teams.

## Say who owns the code

Claude Fable 5.2 pays close attention to who owns the code it works on. In Anthropic’s testing on small coding tasks, the model tended to add to the existing structure when the prompt said nothing about ownership or presented the code base as someone else’s, even when that duplicated existing code. When the prompt said the code base was the model’s own, it often consolidated duplicated code and sometimes made related fixes without being asked.

If you want the model to improve the structure as it works, say that the code is its own:

```text wrap
You are the owner and long-term maintainer of this codebase, and its design is up to you.
```

The ownership sentence makes the model much more likely to consolidate duplicated code into one shared function. In Anthropic’s testing on small coding tasks, the model consolidated duplicated code in under 10 percent of runs without the sentence and in about 75 percent of runs with it.

With this prompt, output tokens rose by about 70 to 80 percent and the model made changes nobody had asked for, many of them new tests and documentation. In some runs, it also changed how an existing feature behaves. A closing PR summary from Claude Fable 5.2 often left out small changes, so review the reported diff and the summary.

Leave the ownership sentence out where the user owns the code and wants it changed as little as possible. A rule that limits scope doesn’t cancel it. In Anthropic’s testing, the model still consolidated duplicated code in more than half of runs when “No drive-by refactors, renames or cleanups” appeared earlier in the same prompt.

## Keep users informed during long turns

Sometimes Claude Fable 5.2 writes little user-facing text during long runs of tool calls. Additionally, the model might make its first tool call without saying what it’s about to do.

First, check that your client receives the model’s updates. On Claude Fable 5.2, the updates the model writes between tool calls come back as [progress-update `thinking` blocks](https://platform.claude.com/docs/en/build-with-claude/thinking/progress-updates). These updates say what the model found and what it’s doing next. Their text is empty at the default `thinking.display` of `"omitted"`. So a client that renders only `text` blocks can look silent during a long agentic turn. Set `display: "updates"` (beta, `thinking-display-updates-2026-08-18` header) to receive a short summary of each update, or `"summarized"` to receive the updates along with summarized reasoning. Then render the non-empty `thinking` blocks between tool calls.

Frequent updates matter most in interactive settings. If that is your use case, try the following:

### Modify your harness

An effective way to encourage communication is to count consecutive tool-calling steps that give the user nothing to read: no `text` block and no `thinking` block with text. Count with `display` set to `"updates"` or `"summarized"`, because at `"omitted"` every `thinking` block is empty. This option works where your platform supports [mid-conversation system messages](https://platform.claude.com/docs/en/build-with-claude/mid-conversation-system-messages). When several pass in a row, you can append this reminder after the latest tool results as a [turn-scoped system message](https://platform.claude.com/docs/en/build-with-claude/mid-conversation-system-messages#turn-scoped-system-messages) (`clear_at: "next_user_message"`, beta, `mid-conversation-system-clear-at-2026-08-21` header):

```text wrap
The user hasn't heard from you in a while: say in a few words what you're doing, then continue.
```

In Anthropic’s testing on multi-turn coding tasks, the reminder roughly halved the longest silent stretch without a noticeable increase in tokens or time.

Leave each reminder in `messages` on later requests. Removing or rewording one edits an earlier turn, which invalidates the thinking blocks after it. See [Send a reminder for one turn](https://platform.claude.com/docs/en/build-with-claude/preserved-thinking/change-tools-or-instructions#per-turn-reminders).

### Signal intent

To receive an opening line before the first tool call, brief updates, and a closing recap, you can also add this text to your system prompt:

```text wrap
Before you start, say in a line what you're about to do; brief updates while you work help the user follow along. Close with a short recap that stands on its own (what you found, what you did, and what's next), so a reader who only sees the last message has the full picture.
```

With this text, the model wrote a message before its first tool call in every run of the coding tasks. Note that output tokens per task increased by roughly 20 percent as a result.

Use this text where a human is directly in the loop. To increase interactive updates, use this text together with the earlier reminder.

### Update system prompt instructions

If you can’t add the reminder in your harness, or your platform has no mid-conversation system messages, add this sentence to your system prompt instead:

```text wrap
Every few tool calls, give the user a one-line update on where things stand.
```

In Anthropic’s testing, this sentence cut most long silent stretches on workflow automation tasks. Expect runs of several tool calls between updates even when you use the reminder together with the opening and recap text. Claude Fable 5.2 works well on long-running asynchronous tasks, so Anthropic recommends the model for work where nobody needs frequent updates.

## Set expectations for subagents

How much Claude Fable 5.2 delegates depends on your harness and tasks. In Anthropic’s testing on short tasks with a minimal subagent tool, it rarely started a subagent. In an agentic coding product whose prompts invite delegation, it delegated readily.

At higher effort levels such as `xhigh` and `max`, Anthropic saw Claude Fable 5.2 use subagents in an agentic coding product to review its own work, which Claude Fable 5.1 didn’t do on the same tasks.

Early testers had good results with Claude Fable 5.2 as the planner and orchestrator for other models. Delegation can speed up work that runs well in parallel. However, subagents can account for a large part of what a session costs, so check which model your subagents use by default.

Change your subagent tool’s description only if Claude Fable 5.2 starts more subagents than your tasks need. A new description is most useful in a harness that already invites delegation and where subagents make up a large share of your token use. If your subagent tool has a plain description and nothing else in your prompts asks for delegation, you likely don’t need one. If your system prompt, skills, or agent files tell the model to delegate, review those lines first.

In the new tool description, state what a subagent adds to the cost of a session, say when delegation is worth it and when it isn’t, and tell the model how to brief a subagent that it starts.

If the model delegates too much, say more about what a subagent costs in your harness, and test the change. In Anthropic’s testing at `high` effort, a longer description focused on this roughly halved the number of subagents compared to a shorter version.

Adapt your description to your requirements and adjust when it tells the model to delegate.

## Keep caution from piling up

Cautious instructions can build up from past sessions through memory, notes, and instruction files. This can be counterproductive when Claude Fable 5.2 follows the instructions closely and asks for unnecessary approval. In early testing, Anthropic saw this mostly when several agents worked together.

If you see this, remove outdated instructions from your agent’s context:

* **Remove notes you no longer need.** Memory can contain old instructions such as “never retry” that the model keeps following, so delete these instructions once they stop being relevant.
* **Name the steps that need no approval.** Telling the model to act more freely is too vague, so list the routine steps that it can take on its own.
* **Check your validation steps.** A condition such as “stop and review at the first error” can block autonomous work, so remove or narrow the stopping conditions that you don’t need.
* **Be explicit about exceptions.** The model treats an instruction that contains “never” as absolute. For example, write “ask for approval before deleting files” instead of “never delete files” if you want the model to keep responsibility over an action. See [Approvals](https://platform.claude.com/docs/en/build-with-claude/prompt-engineering/prompting-claude-fable-5-2#approvals).

Keep your own confirmation step for risky or irreversible actions.

## Review prompts and harnesses designed for earlier models

As you migrate to Claude Fable 5.2, review your prompts and harnesses. In Anthropic’s testing, some instructions and interventions designed for earlier models raised cost, caused side effects, or no longer had an effect. Here are the practices to reconsider:

* **Standing instructions to delegate:** Lines that tell the model to delegate can sit in system prompts, skills, and agent files. Read those files before you migrate and remove the lines you no longer need if the model delegates too much in testing. See [Set expectations for subagents](https://platform.claude.com/docs/en/build-with-claude/prompt-engineering/prompting-claude-fable-5-2#set-expectations-for-subagents).
* **A token budget shown to the model:** Some harnesses show the model a token budget for the task and how much of it is left. The size of that budget changes how much Claude Fable 5.2 spends. In Anthropic’s testing on coding tasks at `high` and `xhigh` effort, removing a large budget lowered cost, with equivalent performance. Test your tasks without it. This finding is about text in the prompt, not the API’s [task budgets](https://platform.claude.com/docs/en/build-with-claude/task-budgets), a beta feature that the testing didn’t cover.
* **Harness code that edits earlier turns:** Claude Fable 5.2 uses [preserved thinking](https://platform.claude.com/docs/en/build-with-claude/preserved-thinking). If your harness changes the system prompt, the tools, or an earlier message between requests, the thinking blocks that follow the changed point in the history become invalid. By default, the Messages API then rejects the request, and the Message Batches API drops those blocks. To shorten the history without this error, use [context editing](https://platform.claude.com/docs/en/build-with-claude/context-editing), or [compaction](https://platform.claude.com/docs/en/build-with-claude/compaction) that keeps no earlier turns after the summary. To have the Messages API drop the blocks too, set `thinking.block_binding.prefix_mismatch_behavior` to `"drop_block"` (beta, `thinking-binding-controls-2026-08-01` header). In Anthropic’s testing, when earlier thinking was dropped on every turn, the model thought again and used more output tokens. That is the worst case, and the increase depends on how often your harness edits earlier turns. Apart from compaction and context editing, keep the history append-only. That keeps the cache hit rate high, and no thinking is dropped. Measure output tokens on your own tasks before you rely on `"drop_block"`. See [Set `prefix_mismatch_behavior`](https://platform.claude.com/docs/en/build-with-claude/preserved-thinking/prefix-checks#mismatch-behavior) and [Change tools or instructions without failing the prefix check](https://platform.claude.com/docs/en/build-with-claude/preserved-thinking/change-tools-or-instructions).
* **The “treat that answer as done” lines:** [Prompting Claude Opus 5.5](https://platform.claude.com/docs/en/build-with-claude/prompt-engineering/prompting-claude-opus-5-5#thinking-instructions-in-chat-system-prompts) offers two sentences for chat system prompts. They tell the model to treat an earlier answer as done and to focus its thinking on the new message. In Anthropic’s testing at `high` effort, these instructions reduced Claude Fable 5.2’s thinking on follow-up questions. The model also became far less likely to point out mistakes in its earlier answers. Leave these lines out where you want the model to keep re-examining its earlier answers. Elsewhere, test whether the model still points out its own mistakes before you adopt the lines.
* **Instructions to think less:** Claude Fable 5.1 usually followed a line such as “answer directly without deliberating.” On Claude Fable 5.2, this addition doesn’t stop the model from thinking at `medium` and above. Remove such lines and lower the effort level, as described in [Calibrate effort](https://platform.claude.com/docs/en/build-with-claude/prompt-engineering/prompting-claude-fable-5-2#calibrate-effort).
* **Style rules for writing:** Claude Fable 5.2 follows them closely, so a hard limit such as “one instruction per sentence, in 20 words or fewer” can make its prose choppy. Remove the rules you no longer need before you add the text in [Make reports easy to follow](https://platform.claude.com/docs/en/build-with-claude/prompt-engineering/prompting-claude-fable-5-2#make-reports-easy-to-follow).
* **Rules, notes, and memories that have built up:** Memory files, notes, and instruction files collect cautions over time, and the model might have written some of them itself. Before you migrate, delete cautions whose reason no longer holds, and rewrite absolute rules with their scope and reason. If a system is already stuck, consider restarting it with its memory and notes trimmed. See [Keep caution from piling up](https://platform.claude.com/docs/en/build-with-claude/prompt-engineering/prompting-claude-fable-5-2#keep-caution-from-piling-up).

## Make reports easy to follow

Early testers rated Claude Fable 5.2’s writing above Claude Fable 5.1’s and similar in clarity to Claude Opus 5.5’s. After long agentic work, however, the people who read Claude Fable 5.2’s final report usually haven’t seen the tool calls or files behind it, so the report needs to make sense on its own.

If you ask Claude Fable 5.2 to write final reports or handoffs, add this text to your system prompt, and adjust it to your readers and your product:

```text wrap
# Communicating clearly
Write for an intelligent but low-context reader. The person reading has not seen your tool calls, your reasoning or the files you opened, and may be switching in from other work. Messages should generally be self-contained: the reader should understand what you mean without having to dig for other context. Put the key points in the first few sentences. Practice progressive disclosure in your sentence order, and do not use undefined references and ideas in line 1 that won't make sense until the reader reaches line 12.

Use plain words, and write in clear, understandable full sentences. Do not use a term or abbreviation that you made up during the work. Say what the thing is in a way any reader would understand. Write mostly in the style of ASD-STE100 Simplified Technical English: short sentences, one idea per sentence, active voice, and consistently using the same word for the same thing. Use a paragraph of flowing prose where ideas connect, and keep bullets for lists of separate items. Leave out unnecessary details unless the reader asks and practice concision, but do ensure that your messages have the key context. Aim to make your user-facing text as human-readable and clear as possible.
```

In Anthropic’s testing on agentic tasks, the text made final reports less dense and reduced the number of semicolons. It also shortened sentences on workflow automation tasks. Depending on your use case, you might want to add instructions about length or ask the model to include specific details.

## Safeguard refusals

Claude Fable 5.2 runs safety classifiers that can decline a request. A declined request returns `stop_reason: "refusal"`, and `stop_details.category` names the [refusal category](https://platform.claude.com/docs/en/build-with-claude/refusals-and-fallback/reference/categories):

* `cyber`: the request could enable cyber harm, such as malware or exploit development.
* `cryptanalysis`: the request could help with research aimed at breaking widely used cryptography deployed in real-world systems, including legacy or deprecated schemes. This category also covers research aimed at solving the math problems that this cryptography relies on.
* `bio`: the request could enable biological harm, such as dangerous lab methods.
* `frontier_llm`: the request might involve work that could speed up frontier AI development.
* `reasoning_extraction`: the request asks the model to reproduce its internal reasoning in the response text.
* `general_harms`: the request falls under another usage-policy area.
* `null`: the refusal doesn’t map to a named category.

Benign cybersecurity and life sciences work can also trigger the `cyber` and `bio` classifiers. If that blocks your organization’s legitimate security work, see Anthropic’s [Cyber Verification Program](https://support.claude.com/en/articles/14604842). For life sciences work on the Claude API, see the [Life Sciences Verification Program](https://www.anthropic.com/news/life-sciences-verification-program). [Claude Mythos 5.2](https://platform.claude.com/docs/en/models/mythos-5-2/overview) offers the same capabilities as Claude Fable 5.2 only to organizations verified through these programs.

On Claude Fable 5.2 and Claude Mythos 5.2, a narrow safeguard can return a `cryptanalysis` refusal for research aimed at breaking widely used cryptography deployed in real-world systems, including legacy or deprecated schemes. Some benign math research can get one too. This safeguard isn’t meant to decline using cryptography in software, though other safeguards might still apply. The Cyber Verification Program doesn’t lift it.

If your prompts, skills, or tool descriptions ask the model to write out its reasoning in the response, remove those instructions. To see how the model reasoned, set `display: "summarized"` and read the thinking blocks. See [Reasoning extraction](https://platform.claude.com/docs/en/build-with-claude/refusals-and-fallback/reference/categories#reasoning-extraction).

To retry a declined request on another model, see [Refusals, fallback, and billing](https://platform.claude.com/docs/en/models/fable-5-2/whats-new-fable-5-2#refusals-fallback-and-billing).

## Where to start

1. Set `effort` to `high` explicitly, then run your evals at `medium` and `xhigh` as well.
2. Read the system prompts, skills, agent files, memory files, notes, and harness text you carry over, and remove or test what [Review prompts and harnesses designed for earlier models](https://platform.claude.com/docs/en/build-with-claude/prompt-engineering/prompting-claude-fable-5-2#review-instructions-written-for-earlier-models) describes.
3. Run your longest agentic tasks, and note where the model stops early, asks for approvals it doesn’t need, goes quiet, delegates more than the task needs, or adds to existing code where you wanted it restructured.
4. Add the text or follow the advice for each behavior you observed, one at a time, and measure its effect and its token cost on your own tasks.