---
title: Prompting Claude Opus 4.8
url: https://platform.claude.com/docs/en/build-with-claude/prompt-engineering/prompting-claude-opus-4-8
description: Behavioral differences and prompting patterns for Claude Opus 4.8, covering verbosity, effort calibration, tool use, subagents, and frontend defaults.
---

This guide covers the prompting patterns specific to Claude Opus 4.8. For the model’s specifications, see [Claude Opus 4.8](https://platform.claude.com/docs/en/models/opus-4-8/overview). To move to the latest Opus model, see the [Claude Opus 5.6 migration guide](https://platform.claude.com/docs/en/models/opus-5-6/migration-guide#migrating-from-claude-opus-4-8). For techniques that apply across all current Claude models, see [Prompting best practices](https://platform.claude.com/docs/en/build-with-claude/prompt-engineering/claude-prompting-best-practices).

Claude Opus 4.8 has particular strengths in long-horizon agentic work, knowledge work, vision, and memory tasks. It performs well on existing Claude Opus 4.7 prompts without changes. The following patterns cover the behaviors that most often require tuning.

## Response length and verbosity

Claude Opus 4.8 calibrates response length to its estimate of the task’s complexity, rather than defaulting to a fixed verbosity. This usually means shorter answers on simple lookups and much longer ones on open-ended analysis.

If your product depends on a certain style or verbosity of output, you might need to tune your prompts. As an example, to decrease verbosity, you might add:

```text wrap
Provide concise, focused responses. Skip non-essential context, and keep examples minimal.
```

If you see specific examples of kinds of verbosity (such as over-explaining), you can add additional instructions in your prompt to prevent them. Positive examples showing how Claude can communicate with the appropriate level of concision tend to be more effective than negative examples or instructions that tell the model what not to do.

## Calibrating effort and thinking depth

The [effort parameter](https://platform.claude.com/docs/en/build-with-claude/effort) allows you to tune Claude’s intelligence versus token spend, trading off capability for faster speed and lower costs. Start with the `xhigh` effort level for coding and agentic use cases, and use a minimum of `high` effort for most intelligence-sensitive use cases. Experiment with other effort levels to further tune token usage and intelligence:

* **`max`:** Max effort can deliver performance gains in some use cases, but might show diminishing returns from increased token usage. This setting can also sometimes be prone to overthinking. Test max effort for intelligence-demanding tasks.
* **`xhigh`:** Extra high effort is the best setting for most coding and agentic use cases.
* **`high`:** This setting balances token usage and intelligence. For most intelligence-sensitive use cases, use a minimum of `high` effort.
* **`medium`:** Good for cost-sensitive use cases that need to reduce token usage while trading off intelligence.
* **`low`:** Reserve for short, scoped tasks and latency-sensitive workloads that are not intelligence-sensitive.

Claude Opus 4.8 respects effort levels strictly, especially at the low end. At `low` and `medium`, the model scopes its work to what was asked rather than going beyond the request. This is good for latency and cost, but on moderately complex tasks running at `low` effort there is some risk of under-thinking.

If you observe shallow reasoning on complex problems, raise effort to `high` or `xhigh` rather than prompting around it. If you need to keep effort at `low` for latency, add targeted guidance:

```text wrap
This task involves multistep reasoning. Think carefully through the problem before responding.
```

Effort is likely to be more important for this model than for any prior Opus, so experiment with it actively when you upgrade.

On Claude Opus 4.8, thinking is off unless you explicitly set `thinking: {type: "adaptive"}`. The triggering behavior for [adaptive thinking](https://platform.claude.com/docs/en/build-with-claude/thinking) is steerable. If you find the model thinking more often than you’d like, which can occur with large or complex system prompts, add guidance to steer it. As always, measure the effect of any prompting changes on performance. Example:

```text wrap
Thinking adds latency and should only be used when it will meaningfully improve answer quality — typically for problems that require multistep reasoning. When in doubt, respond directly.
```

Conversely, if you’re running hard workloads at `medium` and seeing under-thinking, the first lever is to raise effort. If you need finer control, prompt for it directly.

<Note>
  If you are running Claude Opus 4.8 at `max` or `xhigh` effort, set a large max output token budget so the model has room to think and act across its subagents and tool calls. Start at 64k tokens and tune from there.
</Note>

## Tool use triggering

Claude Opus 4.8 has a tendency to favor reasoning over tool calls. This produces better results in most cases. However, increasing the effort setting is a useful lever to increase the level of tool usage, especially in knowledge work. `high` or `xhigh` effort settings show substantially more tool usage in agentic search and coding. For scenarios where you want more tool use, you can also adjust your prompt to explicitly instruct the model about when and how to properly use its tools. For instance, if you find that the model is not using your web search tools, clearly describe why and how it should.

## User-facing progress updates

Claude Opus 4.8 provides more regular, higher-quality updates to the user throughout long agentic traces. If you’ve added scaffolding to force interim status messages (“After every 3 tool calls, summarize progress”), try removing it. If you find that the length or contents of Claude Opus 4.8’s user-facing updates are not well-calibrated to your use case, explicitly describe what these updates should look like in the prompt and provide examples.

## More literal instruction following

Claude Opus 4.8 interprets prompts literally and explicitly, particularly at lower effort levels. It does not silently generalize an instruction from one item to another, and it does not infer requests you didn’t make. The upside of this literalism is precision and less thrash, and it generally performs better for API use cases with carefully tuned prompts, structured extraction, and pipelines where you want predictable behavior. If you need Claude to apply an instruction broadly, state the scope explicitly (for example, “Apply this formatting to every section, not just the first one”).

## Tone and writing style

As with any new model, prose style on long-form writing might shift. Claude Opus 4.8 tends toward a direct, opinionated style with minimal validation-forward phrasing and sparing emoji use. If your product relies on a specific voice, re-evaluate style prompts against the new baseline.

For instance, if your product voice is warmer or more conversational, add:

```text wrap
Use a warm, collaborative tone. Acknowledge the user's framing before answering.
```

## Controlling subagent spawning

Claude Opus 4.8 tends to spawn fewer subagents by default. However, this behavior is steerable through prompting; give Claude Opus 4.8 explicit guidance around when subagents are desirable. A toy example for a coding use case:

```text wrap
Do not spawn a subagent for work you can complete directly in a single response (e.g. refactoring a function you can already see).

Spawn multiple subagents in the same turn when fanning out across items or reading multiple files.
```

## Design and frontend defaults

Claude Opus 4.8 has strong design instincts, with a consistent default house style: warm cream/off-white backgrounds (\~`#F4F1EA`), serif display type (Georgia, Fraunces, Playfair), italic word-accents, and a terracotta/amber accent. This reads well for editorial, hospitality, and portfolio briefs, but is a poor fit for dashboards, dev tools, fintech, healthcare, or enterprise apps. The default appears in slide decks and web UIs.

This default is persistent. Generic instructions (“don’t use cream,” “make it clean and minimal”) tend to shift the model to a different fixed palette rather than producing variety. Two approaches work reliably:

**1. Specify a concrete alternative.** The model follows explicit specs precisely:

```text wrap
Design a desktop landing page for a supplement brand called AEFRM.

The visual direction should come from a cold monochrome atmosphere using pale silver-gray tones that gradually deepen into blue-gray and near-black, similar to a misted metallic surface.

The page should feel sharp and controlled, with a strong sense of structure and restraint.

Use this tonal system across the full page instead of introducing bright accent colors.

Use the uploaded image on the hero design in black and white.

The layout should be built with clear horizontal sections and a centered max-width container. Use 4px corner radius consistently across cards, buttons, inputs, and media frames. Margins should feel generous, with enough empty space around each section so the page breathes.

Typography should use a square, angular sans-serif with wider letter spacing than usual, especially in headings and navigation, so the text feels more engineered and less compressed. Headline text can be large and uppercase, while supporting copy remains short and sparse. The sub texts should be written with Alumni Sans SC in 4-6px like tiny little texts on corners bottom centre like that.

For the structure, start with a hero section containing a strong product statement, one short supporting paragraph, and a clean product placeholder or packshot frame. Below that, add a benefit grid with three or four blocks, then a formulation or ingredients section, and finally a cta.

Buttons should be flat and precise, with subtle hover changes using transition: all 160ms ease out where brightness and border contrast shift slightly rather than using dramatic motion.

Color palette should stay within this range:
#E9ECEC, #C9D2D4, #8C9A9E, #44545B, #11171B.
```

**2. Have the model propose options before building.** This breaks the default and gives users control. If you previously relied on `temperature` for design variety, use this approach; it produces meaningfully different directions across runs. Example prompt:

```text wrap
Before building, propose 4 distinct visual directions tailored to this brief (each as: bg hex / accent hex / typeface — one-line rationale). Ask the user to pick one, then implement only that direction.
```

Additionally, Claude Opus 4.8 requires less frontend design prompting than previous models to avoid generic patterns that users call the “AI slop” aesthetic. With earlier models, Anthropic recommended a lengthier prompt snippet in the [frontend-design skill](https://github.com/anthropics/claude-code/blob/main/plugins/frontend-design/skills/frontend-design/SKILL.md). However, Claude Opus 4.8 generates distinctive, creative front ends with more minimal prompting guidance. This prompt snippet works well with the preceding prompting advice for variety:

```text wrap
<frontend_aesthetics>
NEVER use generic AI-generated aesthetics like overused font families (Inter, Roboto, Arial, system fonts), cliched color schemes (particularly purple gradients on white or dark backgrounds), predictable layouts and component patterns, and cookie-cutter design that lacks context-specific character. Use unique fonts, cohesive colors and themes, and animations for effects and micro-interactions.
</frontend_aesthetics>
```

## Interactive coding products

Claude Opus 4.8’s token usage and behavior can differ between autonomous, asynchronous coding agents with a single user turn and interactive, synchronous coding agents with multiple user turns. Specifically, it tends to use more tokens in interactive settings, primarily because it reasons more after user turns. This can improve long-horizon coherence, instruction following, and coding capabilities in long, interactive coding sessions, but also comes with more token usage. To maximize both performance and token efficiency in coding products, use `xhigh` or `high` effort, add autonomous features such as an auto mode, and reduce the number of human interactions required from your users.

Of course, when limiting the number of required user interactions, it’s important to specify the task, intent, and relevant constraints upfront in the first human turn. Providing well-specified, clear, and accurate task descriptions upfront can help maximize autonomy and intelligence while minimizing extra token usage after user turns. Because Claude Opus 4.8 is more autonomous than prior models, this usage pattern helps to maximize performance. In contrast, ambiguous or underspecified prompts conveyed progressively over multiple user turns tend to relatively reduce token efficiency and sometimes performance.

## Code review harnesses

Claude Opus 4.8 is meaningfully better at finding bugs than prior models, and has both higher recall and precision in internal evals. However, if your code-review harness was tuned for an earlier model, you might initially see lower recall. This is likely a harness effect, not a capability regression. When a review prompt says things such as “only report high-severity issues,” “be conservative,” or “don’t nitpick,” Claude Opus 4.8 might follow that instruction more faithfully than earlier models did: it might investigate the code just as thoroughly, identify the bugs, and then not report findings it determines to be below your stated bar. This can show up as the model doing the same depth of investigation but converting fewer investigations into reported findings, especially on lower-severity bugs. Precision typically rises, but measured recall can fall even though the model’s underlying bug-finding ability has improved.

Some recommended prompt language:

```text wrap
Report every issue you find, including ones you are uncertain about or consider low-severity. Do not filter for importance or confidence at this stage - a separate verification step will do that. Your goal here is coverage: it is better to surface a finding that later gets filtered out than to silently drop a real bug. For each finding, include your confidence level and an estimated severity so a downstream filter can rank them.
```

This prompt can be used without having an actual second step, but moving confidence filtering out of the finding step often helps. If your harness has a separate verification, deduplication, or ranking stage, tell the model explicitly that its job at the finding stage is coverage rather than filtering.

If you do want the model to self-filter in a single pass, be concrete about what the reporting threshold is rather than using qualitative terms such as “important”: for example, “report any bugs that could cause incorrect behavior, a test failure, or a misleading result; only omit nits like pure style or naming preferences.”

Iterate on prompts against a subset of your evals or test cases to validate recall or F1 score gains.

## Computer use

Claude Opus 4.8 supports computer use through the `computer_toolset_20260801` toolset and the `computer_20251124` tool version. It also supports the [browser use tool](https://platform.claude.com/docs/en/agents-and-tools/tool-use/browser-use-tool) (`browser_toolset_20260801`) for tasks inside webpages. [Computer use](https://platform.claude.com/docs/en/agents-and-tools/tool-use/computer-use-tool) capability works across resolutions, up to a maximum resolution of 2576px / 3.75MP. Internal computer use testing shows that sending images at 1080p provides a good balance of performance and cost.

For particularly cost-sensitive workloads, 720p or 1366×768 are lower-cost options with strong performance. Conduct your own testing to find the ideal settings for your use case; experimenting with effort settings can also help tune the model’s behavior.