---
title: Prompting Claude Opus 5
url: https://platform.claude.com/docs/en/build-with-claude/prompt-engineering/prompting-claude-opus-5
description: Behavioral differences and prompting patterns for Claude Opus 5, covering response verbosity, agentic narration, task scoping, subagent delegation, self-correction, and output artifacts when thinking is disabled.
---

This guide covers the prompting patterns specific to Claude Opus 5. For the model’s specifications, see [Claude Opus 5](https://platform.claude.com/docs/en/models/opus-5/overview). For techniques that apply across all current Claude models, see [Prompting best practices](https://platform.claude.com/docs/en/build-with-claude/prompt-engineering/claude-prompting-best-practices).

Claude Opus 5 is built for complex agentic coding and enterprise work, with particular strengths in long-horizon agentic tasks. It performs well out of the box on existing Claude Opus 4.8 prompts. The following patterns cover the behaviors that most often require tuning.

## Capability improvements

Compared with Claude Opus 4.8, the improvements most relevant to prompting are:

* **Agentic coding:** Claude Opus 5 is strongest on difficult coding tasks: multifile features, larger refactors, and end-to-end feature work. It completes full tasks rather than leaving stubs or placeholders, and it performs best when given the complete task specification up front and left to run. It also performs well on easier tasks such as single-turn edits, where the difference from prior models is smaller.
* **Code review and bug-finding:** Claude Opus 5 reviews code with high precision and recall: it finds real bugs at a high rate per pass, and its additional findings are mostly real issues rather than false positives. Accuracy holds at lower effort settings, which supports a fast pass at review time and a more thorough pass later. If your review prompt says “only report high-severity issues” or “be conservative,” the model might follow that instruction literally and report less; ask it to report everything and filter in a separate pass instead.
* **Efficiency at lower effort:** `low` and `medium` [effort](https://platform.claude.com/docs/en/build-with-claude/effort) produce strong quality at a fraction of the tokens and latency of higher settings. Start with the default (`high`) and adjust based on your evals: use `low` and `medium` liberally as your primary control for token cost and response time wherever quality holds, and step up to `xhigh` for demanding coding and agentic work. If you carried effort defaults over from a prior model, re-run an effort sweep on your own evals. See [recommended effort levels](https://platform.claude.com/docs/en/build-with-claude/effort#recommended-effort-levels-for-claude-opus-5) for the full guidance.
* **Vision:** Claude Opus 5 is strong on chart, document, and diagram understanding, and on UI and frontend visual replication. Re-validate any prompt-side vision workarounds you tuned for prior models; they might no longer be needed. Vision performance is strongest when the model has tools to iteratively analyze, crop, and visually verify its work, and tool use is a more cost-effective lever than thinking alone.
* **Long-context work:** Claude Opus 5 has a [1M token context window](https://platform.claude.com/docs/en/build-with-claude/context-windows) as both the default and the maximum, and its instruction following, tool calling, and reasoning stay consistent throughout the window.
* **Office and document tasks:** Claude Opus 5 generates and works with complex, multisheet spreadsheets with non-trivial formulas, and it produces well-structured slide decks. Prompt it with any specific styles or templates it needs to follow.
* **Multiagent coordination:** Claude Opus 5 coordinates teams of subagents well, with effective writer-verifier patterns and few cases of agents overwriting each other’s work. For cost-sensitive workloads, cap delegation; see [Controlling subagent spawning](https://platform.claude.com/docs/en/build-with-claude/prompt-engineering/prompting-claude-opus-5#controlling-subagent-spawning).

## Response length and verbosity

Claude Opus 5’s default user-facing responses run longer than prior Opus models’. The [effort parameter](https://platform.claude.com/docs/en/build-with-claude/effort) controls how much the model [thinks](https://platform.claude.com/docs/en/build-with-claude/thinking/adaptive) rather than how much it says: lowering effort can reduce thinking volume without reliably shortening the visible response. To control response length, prompt for it explicitly.

A short conciseness instruction is effective. For example, for a user-facing multi-turn product:

```text wrap
Keep responses focused, brief, and concise. Keep disclaimers and caveats short, and spend most of the response on the main answer. When asked to explain something, give a high-level summary unless an in-depth explanation is specifically requested.
```

In a long system prompt, pair the instruction with a short reminder near the end of the prompt:

```text wrap
<tone_preference>
Keep outputs reasonably concise.
</tone_preference>
```

## User-facing progress updates

Claude Opus 5 narrates readily during agentic work: it tends to announce what it is about to do, and its per-message output in agentic sessions is often longer than prior models’. It benefits from explicit guidance on how to communicate with the user during a task. To tune narration down, describe the cadence and shape you want:

```text wrap
Before your first tool call, say in one sentence what you're about to do. While working, give a brief update only when you find something important or change direction. When you finish, lead with the outcome: your first sentence should answer "what happened" or "what did you find," with supporting detail after it for readers who want it.
```

To tune narration up, or change its style, the same lever applies in the other direction: explicitly describe what updates should look like and provide examples. Positive examples of the communication style you want tend to be more effective than instructions about what not to do.

## Written deliverable length

Separate from conversational verbosity, files that Claude Opus 5 writes to disk (reports, Markdown documents, summaries) are often longer than on prior models. If your product includes Claude-authored documents, add explicit length calibration:

```text wrap
Match the length of written documents to what the task needs: cover the substance, but do not pad with filler sections, redundant summaries, or boilerplate.
```

## Task scope and over-verification

Claude Opus 5 verifies its own work without being told to. If your prompt contains explicit verification instructions (“include a final verification step for any non-trivial task,” “use a subagent to verify”), remove them: instructions like these cause over-verification on Claude Opus 5, and removing them reduces wasted tokens with no loss in quality. The same applies to legacy harness scaffolding that adds separate verification steps.

Claude Opus 5 can also expand the scope of a task, adding steps that weren’t requested or applying its own judgment about what the task should be. For narrow tasks, constrain scope explicitly:

```text wrap
Deliver what was asked, at the scope intended. Make routine judgment calls yourself, and check in only when different readings of the request would lead to materially different work. If the request seems mistaken or a better approach exists, say so in a sentence and continue with the task as asked rather than quietly narrowing, widening, or transforming it. Finish the whole task, and stop short of actions that are clearly beyond what was asked.
```

## Controlling subagent spawning

Claude Opus 5 delegates to subagents more readily than prior models. Delegation is worthwhile for genuinely independent, sizeable tracks of work, but it multiplies cost and time when applied to small tasks. If your harness supports subagents, give explicit guidance on which scenarios warrant delegation, or set deterministic caps on how many agents can be launched. For example:

```text wrap
Delegate to a subagent only for large tasks that are genuinely independent and parallelizable, such as a wide multi-file investigation. Do not delegate work you can finish yourself in a handful of tool calls, and do not use subagents to verify or double-check your own work. If one subagent can complete the task, use one rather than several, and keep spawn counts low.
```

If your harness is Claude Code or the Claude Agent SDK, the deterministic caps are the `CLAUDE_CODE_MAX_SUBAGENT_SPAWN_DEPTH` and `CLAUDE_CODE_MAX_CONCURRENT_SUBAGENTS` environment variables and the SDK’s `max_budget_usd` (typescript: `maxBudgetUsd`) option. Older versions of Claude Code don’t have them, so update Claude Code and any pinned SDK before pointing your harness at Claude Opus 5. Claude Code adds a delegation instruction of its own on Claude Opus 5 only when you use its `claude_code` system prompt preset; with a custom or omitted system prompt, add a delegation instruction such as the example in this section yourself. See [Cap subagent depth, concurrency, and spend](https://code.claude.com/docs/en/agent-sdk/subagents#cap-subagent-depth-concurrency-and-spend) in the Agent SDK docs.

## Self-correction

Claude Opus 5 catches and fixes its own mistakes well without prompting. Avoid instructing re-checks it already performs (“double-check your answer,” “re-verify before responding”); like verification instructions, these compound with the model’s own behavior and add cost without improving results.

The model also narrates corrections to its earlier statements more than prior models do, which can be undesirable in user-facing products. To limit correction narration to corrections that matter:

```text wrap
Only correct an earlier statement when the error would change the user's code, conclusions, or decisions. State corrections plainly and briefly, then continue the task. For slips that change nothing for the user, make the fix and move on without noting it.
```

## Running with thinking disabled

Claude Opus 5 runs with [thinking](https://platform.claude.com/docs/en/build-with-claude/thinking) on by default, and thinking can be disabled only at [effort](https://platform.claude.com/docs/en/build-with-claude/effort) `high` or below. A request that combines `thinking: {"type": "disabled"}` with effort `xhigh` or `max` returns a 400 error. With thinking disabled, two artifacts can occasionally appear in the model’s visible output. The primary mitigation for both is to keep thinking enabled and control token cost with lower effort levels instead of disabling thinking: for most tasks, thinking enabled at `low` effort performs better than thinking disabled at similar cost.

**Tool calls as text.** With thinking disabled, the model occasionally writes a tool call into its user-facing text instead of emitting a structured `tool_use` block. The turn completes normally and the call never runs, and in agentic loops the leaked text stays in the conversation history, so later turns are affected as well. This is most common on tool-heavy workloads such as search.

**Internal XML tags in output.** With thinking disabled, the model can emit `<thinking>` tags or other internal XML tags into its visible response. If your system prompt contains a rule instructing the model not to think or not to reason, remove it; that kind of instruction increases tag leakage.

For integrations that must keep thinking disabled, a single combined instruction mitigates both artifacts: it gives the model explicit permission to speak before a tool call, an alternative to forcing a call when no tool fits, and a general rule against internal tags:

```text wrap
When you use a tool, you may say a brief sentence first. If no tool can express what the user asked for, say so instead of guessing. Do not include internal or system XML tags in your response.
```

Instructions that call out thinking tags by name are less effective than the general form, so avoid naming them specifically.

## Reasoning in the response

Prompts, skills, and tool descriptions that ask Claude Opus 5 to write its thinking or reasoning, verbatim or in a fixed format, might be declined with the `reasoning_extraction` [refusal category](https://platform.claude.com/docs/en/build-with-claude/refusals-and-fallback/reference/categories). Ask for a short explanation of the answer or a summary of the actions taken instead, and, if you need the reasoning, keep thinking on and read the [summarized thinking](https://platform.claude.com/docs/en/build-with-claude/thinking/reference/blocks#summaries) blocks (`display: "summarized"`). See [Reasoning extraction](https://platform.claude.com/docs/en/build-with-claude/refusals-and-fallback/reference/categories#reasoning-extraction).