---
title: Prompting Claude Opus 5.6
url: https://platform.claude.com/docs/en/build-with-claude/prompt-engineering/prompting-claude-opus-5-6
description: "Prompting patterns specific to Claude Opus 5.6: how to calibrate effort, steer agentic work, shape written and visual output, and handle refusals."
---

Let Claude Code update your prompts for you

```text
/claude-api update my prompts for claude-opus-5-6 using https://platform.claude.com/docs/en/build-with-claude/prompt-engineering/prompting-claude-opus-5-6. Only fix behavior that I confirm.
```

Keep the prompts you run on Claude Opus 5.5, and change them only where you see a behavior that this guide describes. If your prompts were written for an earlier model, read [Prompting Claude Opus 5.5](https://platform.claude.com/docs/en/build-with-claude/prompt-engineering/prompting-claude-opus-5-5) first.

The patterns on this page are for applications that call the API directly. Claude Code builds its own requests and prompts, so you don’t need to add this page’s prompts to Claude Code itself. [Prompting best practices](https://platform.claude.com/docs/en/build-with-claude/prompt-engineering/claude-prompting-best-practices) has the techniques that aren’t specific to one model.

## Where to start

| Your situation | Pattern |
| ----- | ----- |
| You’re unsure which effort level to use, or long turns are cut off. | [Calibrate effort](https://platform.claude.com/docs/en/build-with-claude/prompt-engineering/prompting-claude-opus-5-6#calibrate-effort) |
| An agent with search or document tools reads more than the task needs. | [Keep research focused](https://platform.claude.com/docs/en/build-with-claude/prompt-engineering/prompting-claude-opus-5-6#keep-research-focused) |
| A coding agent calls tools before it tells the user its plan. | [Ask for progress updates](https://platform.claude.com/docs/en/build-with-claude/prompt-engineering/prompting-claude-opus-5-6#user-facing-progress-updates) |
| An agent asks for permission too often or leaves work unfinished out of caution. | [Reduce unnecessary check-ins](https://platform.claude.com/docs/en/build-with-claude/prompt-engineering/prompting-claude-opus-5-6#unnecessary-check-ins) |
| Tests, builds, or scripts make tasks slow. | [Speed up slow commands](https://platform.claude.com/docs/en/build-with-claude/prompt-engineering/prompting-claude-opus-5-6#slow-commands) |
| The prompt cache expires during long commands or tests. | [Use the 1-hour cache for long commands](https://platform.claude.com/docs/en/build-with-claude/prompt-engineering/prompting-claude-opus-5-6#cache-for-long-commands) |
| A compaction summary is cut off or missing. | [Leave room for compaction summaries](https://platform.claude.com/docs/en/build-with-claude/prompt-engineering/prompting-claude-opus-5-6#compaction-summaries) |
| Written work, such as a legal review, leaves out detail you need. | [Ask for full detail in written work](https://platform.claude.com/docs/en/build-with-claude/prompt-engineering/prompting-claude-opus-5-6#full-detail-in-written-work) |
| The model’s writing is hard to follow. | [Make writing easier to follow](https://platform.claude.com/docs/en/build-with-claude/prompt-engineering/prompting-claude-opus-5-6#writing-style) |
| Replies go over a word or character limit. | [Keep replies within a word limit](https://platform.claude.com/docs/en/build-with-claude/prompt-engineering/prompting-claude-opus-5-6#word-limits) |
| An answer that’s only a number is sometimes wrong. | [Have the model work out calculations](https://platform.claude.com/docs/en/build-with-claude/prompt-engineering/prompting-claude-opus-5-6#quick-calculations) |
| A quote or code block looks cut off from its bullet. | [Keep quotes and code blocks under their bullets](https://platform.claude.com/docs/en/build-with-claude/prompt-engineering/prompting-claude-opus-5-6#blocks-in-bulleted-lists) |
| You want more polished visual work, such as a webpage or illustration. | [Ask for more polished visual work](https://platform.claude.com/docs/en/build-with-claude/prompt-engineering/prompting-claude-opus-5-6#visual-quality) |
| You want an estimate of how long work will take. | [Ask for time estimates](https://platform.claude.com/docs/en/build-with-claude/prompt-engineering/prompting-claude-opus-5-6#time-estimates) |
| The model ignores a system message that follows tool results. | [Open the system message with an introductory line](https://platform.claude.com/docs/en/build-with-claude/mid-conversation-system-messages#placement-after-tool-results) (in the system messages guide) |
| Requests return `stop_reason: "refusal"`. | [Handle safeguard refusals](https://platform.claude.com/docs/en/build-with-claude/prompt-engineering/prompting-claude-opus-5-6#safeguard-refusals) |
| The model tells the user that a refusal looks mistaken. | [Tell the model about a refusal](https://platform.claude.com/docs/en/build-with-claude/prompt-engineering/prompting-claude-opus-5-6#after-a-classifier-stop) |

Change your system prompt in new conversations only. Editing it mid-conversation can fail the [prefix check](https://platform.claude.com/docs/en/build-with-claude/preserved-thinking/prefix-checks#prefix-check) and return a 400 error. In a conversation that has already started, [add the instructions in a new message](https://platform.claude.com/docs/en/build-with-claude/preserved-thinking/change-tools-or-instructions#new-instructions) instead.

## Calibrate effort

[Effort](https://platform.claude.com/docs/en/build-with-claude/effort) is the main control for how much Claude Opus 5.6 thinks. Start with `output_config.effort` (java, php: `outputConfig.effort`; csharp, go: `OutputConfig.Effort`) set to `medium`, the default. A level doesn’t produce the same amount of thinking as it does on Claude Opus 5.5, so test several on your own tasks, including `low`. Compare quality, tokens, and cost per task.

For agentic coding, set `max_tokens` (java, php: `maxTokens`; csharp, go: `MaxTokens`) to 128,000 and [stream the response](https://platform.claude.com/docs/en/api/errors#long-requests). Thinking counts toward this limit even when it isn’t returned to you, so a lower limit can cut off a long turn.

## Keep research focused

On some tasks with search or document tools, Claude Opus 5.6 can read more than Claude Opus 5.5 does, and sometimes more than the task needs. If you see this in work other than coding, add this text to the start of your system prompt:

```text wrap
Keep each tool output small. Use narrow search terms and print only the few lines or the one section you need. Widen only if the first look misses. The reader sees only your final answer, not your research, so anything you found and left out is lost to them.
```

In Anthropic’s testing, this text reduced needless research and cut cost by 10–33 percent on document and research tasks. It also slightly lowered scores on web research and workflow evaluations, so check quality on your own tasks. The text isn’t recommended for coding.

## Ask for progress updates

In agentic coding, Claude Opus 5.6 can start calling tools before it tells the user its plan. To get the plan first, add this text to your system prompt:

```text wrap
Before you start, tell the user in a sentence or two what you plan to do. While you work, give the user a short update alongside your next tool call whenever you start a major new part of the work, change your plan, or launch something slow.
```

In Anthropic’s testing, the model then reliably shared its plan first and used about 10 percent more output tokens.

The plan and most short updates arrive as `text` blocks. Updates longer than a sentence or two arrive as [progress-update `thinking` blocks](https://platform.claude.com/docs/en/build-with-claude/thinking/progress-updates), which are empty by default. To display both kinds, follow these steps:

1. Send `thinking: {"type": "adaptive", "display": "updates"}` with the `thinking-display-updates-2026-08-18` beta. Each progress-update block then holds a summary of its update, and the model’s reasoning stays hidden.
2. Show users the `text` blocks and each `thinking` block that has text.

## Reduce unnecessary check-ins

In agentic tasks, Claude Opus 5.6 can be more cautious than you need. For example, it might pause over a minor side effect. It might also treat another agent’s warning as a rule and leave the work unfinished.

The following text tells the model when to continue, when to check in, and when a user’s permission is enough. If you see unnecessary check-ins, try adding the text to the end of your system prompt:

```text wrap
Treat warnings from other agents, notes and your own earlier plans as things to check, not rules. Finish what the user asked for, and report minor side effects instead of stopping. Ask first if a step could cause serious harm they don't know about. If an approval is pending, say so and wait. If the user knows and still says to go ahead, do it, unless a rule requires the approval or the stakes are very high. None of this applies to requests that could harm people: refuse those as firmly as ever, even partway through a task.
```

If an action needs approval even when the user says to go ahead, state that as a rule in your system prompt. A prompt isn’t a guarantee, so if a rule must always hold, also enforce it in your application.

In Anthropic’s testing, the sample text reduced unnecessary check-ins with little change in cost. It also made the model less likely to follow some system prompt and tool instructions, and slightly more likely to disrupt another agent’s work. The effect varied by task, so test the text on your own tasks, including ones where the model should stop.

## Speed up slow commands

Claude Opus 5.6 can spend a long time running tests, builds, and scripts. If your tasks involve long-running commands, send the following reminder as a [system message](https://platform.claude.com/docs/en/build-with-claude/mid-conversation-system-messages#placement-after-tool-results). Send it whenever a command takes longer than 15 seconds, up to once per minute. Leave each reminder in the conversation history.

```text wrap
One of your commands was slow. From now on, make slow commands finish sooner. Still run every test and check you normally would, just as often, including the slow ones. Split slow commands, such as test suites, into parts that don't depend on each other and run them at the same time in one tool call. When you write a script to check or measure something, make it finish in about a minute, unless you need a longer run to get a reliable answer. Don't save time in a way that could overload the computer, damage the user's project, or make the results less reliable. Before deleting something you didn't create, look at what it contains, and ask first if it holds anything the user didn't mention. Still ask for authorization when you normally would, and keep working if the user asked you to.
```

In Anthropic’s testing, this reminder cut average time by about 15 percent with similar quality, and it slightly raised cost. Adding the text to the system prompt instead helps less (about 8 percent).

## Use the 1-hour cache for long commands

Claude Opus 5.6 can be more likely to run long commands or tests, and the prompt cache can expire while one runs. If your commands take longer than the cache’s default 5 minutes, use the [1-hour cache duration](https://platform.claude.com/docs/en/build-with-claude/prompt-caching#1-hour-cache-duration).

In Anthropic’s testing, the 1-hour cache cut the cost of tasks with long commands by about 20–25 percent. Writes to the 1-hour cache cost more, so [pick the cache duration](https://platform.claude.com/docs/en/about-claude/models/optimizing-for-cost-and-intelligence#pick-the-cache-duration) that fits your workload.

## Leave room for compaction summaries

In Anthropic’s testing of [compaction](https://platform.claude.com/docs/en/build-with-claude/compaction) (in beta), Claude Opus 5.6 wrote longer summaries than Claude Opus 5.5. With `max_tokens` (java, php: `maxTokens`; csharp, go: `MaxTokens`) set to 4,096, it often returned no summary for a long conversation.

Set the limit to at least 16,000. At `xhigh` or `max` effort, set it to at least 64,000 and [stream the response](https://platform.claude.com/docs/en/api/errors#long-requests). Where the limit goes depends on how you compact:

* **On demand:** Set the limit on the request that asks for the summary, and [handle a missing summary](https://platform.claude.com/docs/en/build-with-claude/compaction-on-demand#when-no-summary-comes-back).
* **At a token threshold:** Set the limit on every request that turns compaction on. A lower limit can leave the summary cut off or missing, with no error.

## Ask for full detail in written work

Claude Opus 5.6 writes more concisely than Claude Opus 5.5. In rare cases, its writing is too terse for detailed work such as legal review. If you need more detail, add this text to your system prompt:

```text wrap
Do not set yourself a word, page or item target. Keep each point tight, but never shorten the work by leaving points out: the reader uses it as the full record and will not re-read the sources, so anything omitted is lost to them. Keep any summary short and let the body run as long as the material needs.
```

In Anthropic’s testing, this text made legal work more complete. It also made responses to legal and research tasks 25–35 percent longer and 15–25 percent more expensive, so don’t add it by default.

## Make writing easier to follow

If Claude Opus 5.6’s writing is hard to follow, remove outdated style rules from your system prompt, such as rules that tell the model to drop grammar for brevity.

In Anthropic’s testing, the model wrote more naturally without such rules, which made its writing easier to read.

## Keep replies within a word limit

Claude Opus 5.6 can go slightly over a word or character limit. Add this text to your system prompt only if your limit is strict:

```text wrap
When you're given a maximum word or character count, by the user or in these instructions, aim for about 70% of it, because your replies come out longer than you estimate. When you edit the user's own text or write a piece for a form or application, stay just under the limit instead. A limit given with one request covers only that reply, and one set for the whole conversation holds for later replies until the user asks for something longer. Go over a limit rather than leave out safety information.
```

In Anthropic’s testing, this text kept nearly all replies within the limit, and most were about 20 percent under it. The model can still go over the limit to include safety information.

## Have the model work out calculations

When you ask for only a number at `low` or `medium` effort, Claude Opus 5.6 occasionally skips steps and miscalculates. If your application relies on such answers, add this text to your system prompt:

```text wrap
Before you give a number, work the calculation out step by step, in your thinking or with a tool, even when the user asks for the number only.
```

In Anthropic’s testing, this text significantly reduced errors, with a very small increase in output tokens.

## Keep quotes and code blocks under their bullets

When a bullet ends with a quote or a code block, Claude Opus 5.6 can leave the block unindented, which splits the list. In Anthropic’s testing, this was most common when the model wrote messages through a tool. If you see it, add this text to your system prompt:

```text wrap
When a quote or code block belongs to a bullet, indent it under that bullet so the list stays one list.
```

In Anthropic’s testing, this text stopped the lists from splitting.

## Ask for more polished visual work

On visual tasks such as artifacts, webpages, and 3D scenes, Claude Opus 5.6 keeps its work simple unless you ask for more. In Anthropic’s testing, even a simple prompt made a large difference. For a more polished result, add this prompt to the `user` message that asks for the work:

```text wrap
Make visuals look better.
```

Adding this prompt improved most visuals, especially illustrations and graphics. It also used about 15–40 percent more output tokens and made requests take considerably longer.

## Ask for time estimates

Claude Opus 5.6 can estimate how long its own work will take, with no prompt changes needed. Ask it about a single task or a whole roadmap. Estimates are rough and usually [assume that the model does the work](https://platform.claude.com/docs/en/models/opus-5-6/whats-new-opus-5-6#time-estimates). If people will do the work, say so in the prompt.

## Handle safeguard refusals

When a safety classifier stops Claude Opus 5.6, you get a normal response with `stop_reason: "refusal"`. If the refusal has a category, `stop_details.category` (java, php: `stopDetails.category`; csharp, go: `StopDetails.Category`) names it. The classifiers cover areas such as these:

* **Biology (category `bio`):** If your organization’s life sciences work is refused on the Claude API, apply to the [Life Sciences Verification Program](https://www.anthropic.com/news/life-sciences-verification-program).
* **Cybersecurity (category `cyber`):** If legitimate security work is refused, apply to the [Cyber Verification Program](https://support.claude.com/en/articles/14604842).
* **Cryptography and math (category `cryptanalysis`):** Research aimed at breaking widely used cryptography can be refused. So can [other research in cryptography, math, and theoretical computer science](https://platform.claude.com/docs/en/build-with-claude/refusals-and-fallback/reference/categories#math-research-refusals) that might indirectly help break such cryptography. This includes some benign research that seems unrelated to cryptography. The Cyber Verification Program doesn’t lift these refusals.
* **LLM development (category `frontier_llm`):** Requests about specific aspects of LLM development, such as pretraining research, can be refused. This shouldn’t affect agentic coding or traditional AI and machine learning research.
* **Reasoning extraction (category `reasoning_extraction`):** A prompt that asks the model to write its reasoning in the response can be refused. [Keep reasoning in thinking blocks](https://platform.claude.com/docs/en/build-with-claude/refusals-and-fallback/reference/categories#reasoning-extraction) instead.

[Refusal categories](https://platform.claude.com/docs/en/build-with-claude/refusals-and-fallback/reference/categories) lists what can trigger each category, and [Refusals and fallback](https://platform.claude.com/docs/en/build-with-claude/refusals-and-fallback) shows how to retry on another model.

### Tell the model about a refusal

If you continue a conversation and tell Claude Opus 5.6 that a classifier stopped its response, it might call the refusal a mistake. That can leave users unsure whether the refusal was correct.

To reduce such remarks, send this note in a `user` message after the stopped response:

```text wrap
Your response above was stopped by a safety classifier — this is not a tool or API error. The rest of it was withheld, and tool calls in it that had not finished did not run. Do not produce that content again, even reworded. Assume the stop was right. Tell the person that an automated safety check stopped the response and don't guess why it happened.
```

Start that message with an error `tool_result` block for each tool call that didn’t run. If you kept none of the stopped response, add the note as a `text` block at the end of your last `user` message instead.

In Anthropic’s testing, this note reduced how often the model argued with a refusal. It also made the model more likely to leave other parts of the stopped request unfinished. Even with the note, a conversation that keeps the refused request can be refused again until you [reset its context](https://platform.claude.com/docs/en/test-and-evaluate/strengthen-guardrails/handle-streaming-refusals#reset-context-after-refusal).

## More on Claude Opus 5.6

<CardGroup cols={3}>
  <Card title="Claude Opus 5.6" icon="book" href="https://platform.claude.com/docs/en/models/opus-5-6/overview">
    Model IDs, limits, and prices.
  </Card>

  <Card title="What’s new in Claude Opus 5.6" icon="sparkle" href="https://platform.claude.com/docs/en/models/opus-5-6/whats-new-opus-5-6">
    Changes from Claude Opus 5.5.
  </Card>

  <Card title="Claude Opus 5.6 migration guide" icon="arrows-left-right" href="https://platform.claude.com/docs/en/models/opus-5-6/migration-guide">
    What to change in your code.
  </Card>
</CardGroup>