---
title: Prompting Claude Sonnet 5
url: https://platform.claude.com/docs/en/build-with-claude/prompt-engineering/prompting-claude-sonnet-5
description: Behavioral differences and prompting patterns for Claude Sonnet 5, covering effort, adaptive thinking defaults, and tool use.
---

This guide covers the prompting patterns specific to Claude Sonnet 5. For the model’s specifications, see [Claude Sonnet 5](https://platform.claude.com/docs/en/models/sonnet-5/overview). For techniques that apply across all current Claude models, see [Prompting best practices](https://platform.claude.com/docs/en/build-with-claude/prompt-engineering/claude-prompting-best-practices).

Claude Sonnet 5 has particular strengths in coding and agentic tasks. It performs well out of the box on existing Claude Sonnet 4.6 prompts. The patterns in this guide cover the behaviors that most often require tuning.

## Response length and verbosity

Claude Sonnet 5 calibrates response length to the complexity of the task rather than defaulting to a fixed verbosity. This usually means shorter answers on simple lookups and longer ones on open-ended analysis.

If your product depends on a certain style or verbosity of output, you might need to tune your prompts. As an example, to decrease verbosity, you might add:

```text wrap
Provide concise, focused responses. Skip non-essential context, and keep examples minimal.
```

If you see specific kinds of verbosity (such as over-explaining), you can add additional instructions in your prompt to prevent them. Positive examples showing how Claude can communicate with the appropriate level of concision tend to be more effective than negative examples or instructions that tell the model what not to do.

## Calibrating effort and thinking depth

The [effort parameter](https://platform.claude.com/docs/en/build-with-claude/effort) allows you to tune Claude’s intelligence versus token spend, trading off capability for faster speed and lower costs. On Claude Sonnet 5, effort defaults to `high`, the same as on Claude Sonnet 4.6. For the hardest coding and agentic tasks, raise effort to `xhigh`. Experiment with other effort levels to further tune token usage and intelligence:

* **`max`:** Absolute maximum capability with no constraints on token spending.
* **`xhigh`:** Extra high effort is the recommended setting for the hardest coding and agentic use cases.
* **`high`:** The default. This setting balances token usage and intelligence for most use cases.
* **`medium`:** Good for cost-sensitive use cases that need to reduce token usage while trading off intelligence.
* **`low`:** Reserve for short, scoped tasks and latency-sensitive workloads that are not intelligence-sensitive.

As a rough cross-model mapping when migrating: Claude Sonnet 5 at medium is comparable in intelligence to Claude Sonnet 4.6 at high, and Claude Sonnet 5 at high is comparable to Claude Sonnet 4.6 at max. When benchmarking, match by observed thinking length rather than effort name.

Claude Sonnet 5 respects effort levels strictly, especially at the low end. At `low` and `medium`, the model scopes its work to what was asked rather than going beyond the request. This is good for latency and cost, but on moderately complex tasks running at `low` effort there is some risk of under-thinking.

If you observe shallow reasoning on complex problems, raise effort to `high` or `xhigh` rather than prompting around it. If you need to keep effort at `low` for latency, add targeted guidance:

```text wrap
This task involves multistep reasoning. Think carefully through the problem before responding.
```

On Claude Sonnet 5, [adaptive thinking](https://platform.claude.com/docs/en/build-with-claude/thinking) is on by default. Requests without a `thinking` field run with adaptive thinking. This is a change from Claude Sonnet 4.6, where the same requests ran without thinking. To turn thinking off entirely, pass `thinking: {type: "disabled"}`. Because `max_tokens` is a hard limit on total output (thinking plus response text), revisit it for workloads that ran without thinking on Claude Sonnet 4.6. If you were previously using thinking off with Claude Sonnet 4.6, try thinking on with lower effort levels for Claude Sonnet 5.

The triggering behavior for adaptive thinking is steerable. If you find the model emitting thinking blocks more often than you’d like, which can occur with large or complex system prompts, add guidance to steer it. As always, measure the effect of any prompting changes on performance. Example:

```text wrap
Thinking adds latency and should only be used when it will meaningfully improve answer quality, typically for problems that require multistep reasoning. When in doubt, respond directly.
```

Conversely, if you’re running hard workloads at `medium` and seeing under-thinking, the first lever is to raise effort. If you need finer control, prompt for it directly.

Manual extended thinking (`thinking: {type: "enabled", budget_tokens: N}`) is not supported on Claude Sonnet 5 and returns a 400 error. It was deprecated on Claude Sonnet 4.6 and is now removed. Use adaptive thinking with the effort parameter instead.

<Note>
  If you are running Claude Sonnet 5 at `high`, `xhigh`, or `max` effort, leave headroom in `max_tokens` so the model has room for thinking and tool calls. On long tasks, adaptive thinking can use a large share of the budget; if the budget is tight, you might see a response that is almost entirely thinking followed by a truncated answer and `stop_reason: "max_tokens"`. Raising `max_tokens` or dropping to `medium` effort resolves this. Because Claude Sonnet 5 uses a new tokenizer that produces approximately 30 percent more tokens for the same text, `max_tokens` limits tuned for Claude Sonnet 4.6 might truncate equivalent output. The exact increase depends on the content and workload shape.
</Note>

## Tool use triggering

Claude Sonnet 5 is more agentic than Claude Sonnet 4.6 by default and reaches for tools and runs self-verification loops more readily. With thinking disabled, the model is less likely to reach for tools or consider searching; if you rely on tool calls with thinking off, add an explicit nudge in the system prompt. Effort is also a lever for tool usage: `high` or `xhigh` effort settings show substantially more tool usage in agentic search and coding. For scenarios where you want more tool use, you can also adjust your prompt to explicitly instruct the model about when and how to properly use its tools. For instance, if you find that the model is not using your web search tools, clearly describe why and how it should.

## User-facing progress updates

Claude Sonnet 5 provides regular, higher-quality updates to the user throughout long agentic traces. If you’ve added scaffolding to force interim status messages (“After every 3 tool calls, summarize progress”), try removing it. If you find that the length or contents of Claude Sonnet 5’s user-facing updates are not well-calibrated to your use case, explicitly describe what these updates should look like in the prompt and provide examples.

## More literal instruction following

Claude Sonnet 5 interprets prompts literally and explicitly, particularly at lower effort levels. It does not silently generalize an instruction from one item to another, and it does not infer requests you didn’t make. The upside of this literalism is precision, and it generally performs better for API use cases with carefully tuned prompts, structured extraction, and pipelines where you want predictable behavior. If you need Claude to apply an instruction broadly, state the scope explicitly (for example, “Apply this formatting to every section, not just the first one”).

## Tone and writing style

As with any new model, prose style on long-form writing might shift. If your product relies on a specific voice, re-evaluate style prompts against the new baseline.

For instance, if your product voice is warmer or more conversational, add:

```text wrap
Use a warm, collaborative tone. Acknowledge the user's framing before answering.
```

If you previously relied on `temperature` for stylistic variety, note that setting `temperature`, `top_p`, or `top_k` returns a 400 error on Claude Sonnet 5. This constraint is new for Sonnet-class models. Remove these parameters when migrating, and use system-prompt instructions to guide tone and variety instead.

## Design and frontend defaults

Claude Sonnet 5 might settle into a consistent default visual style on open-ended frontend and design briefs. A default house style can read well for some briefs but be a poor fit for dashboards, dev tools, fintech, healthcare, or enterprise apps.

Generic instructions (“don’t use that color,” “make it clean and minimal”) tend to shift the model to a different fixed palette rather than producing variety. Two approaches work reliably:

**1. Specify a concrete alternative.** The model follows explicit specs precisely:

```text wrap
Design a desktop landing page for a supplement brand called AEFRM.

The visual direction should come from a cold monochrome atmosphere using pale silver-gray tones that gradually deepen into blue-gray and near-black, similar to a misted metallic surface.

The page should feel sharp and controlled, with a strong sense of structure and restraint.

Use this tonal system across the full page instead of introducing bright accent colors.

Use the uploaded image on the hero design in black and white.

The layout should be built with clear horizontal sections and a centered max-width container. Use 4px corner radius consistently across cards, buttons, inputs, and media frames. Margins should feel generous, with enough empty space around each section so the page breathes.

Typography should use a square, angular sans-serif with wider letter spacing than usual, especially in headings and navigation, so the text feels more engineered and less compressed. Headline text can be large and uppercase, while supporting copy remains short and sparse. The sub texts should be written with Alumni Sans SC in 4-6px like tiny little texts on corners bottom centre like that.

For the structure, start with a hero section containing a strong product statement, one short supporting paragraph, and a clean product placeholder or packshot frame. Below that, add a benefit grid with three or four blocks, then a formulation or ingredients section, and finally a cta.

Buttons should be flat and precise, with subtle hover changes using transition: all 160ms ease out where brightness and border contrast shift slightly rather than using dramatic motion.

Color palette should stay within this range:
#E9ECEC, #C9D2D4, #8C9A9E, #44545B, #11171B.
```

**2. Have the model propose options before building.** This breaks the default and gives users control. Because `temperature` is not accepted on Claude Sonnet 5, this approach is the recommended way to produce meaningfully different design directions across runs. Example prompt:

```text wrap
Before building, propose 4 distinct visual directions tailored to this brief (each as: bg hex / accent hex / typeface, plus a one-line rationale). Ask the user to pick one, then implement only that direction.
```

To steer away from generic patterns that users call the “AI slop” aesthetic, you can include a short directive in your system prompt. The [frontend-design skill](https://github.com/anthropics/claude-code/blob/main/plugins/frontend-design/skills/frontend-design/SKILL.md) provides a fuller treatment, but this snippet works well alongside the preceding variety approaches:

```text wrap
<frontend_aesthetics>
NEVER use generic AI-generated aesthetics like overused font families (Inter, Roboto, Arial, system fonts), cliched color schemes (particularly purple gradients on white or dark backgrounds), predictable layouts and component patterns, and cookie-cutter design that lacks context-specific character. Use unique fonts, cohesive colors and themes, and animations for effects and micro-interactions.
</frontend_aesthetics>
```

## Interactive coding products

Token usage and behavior can differ between autonomous, asynchronous coding agents with a single user turn and interactive, synchronous coding agents with multiple user turns. To maximize both performance and token efficiency in coding products, use `xhigh` or `high` effort, add autonomous features such as an auto mode, and reduce the number of human interactions required from your users.

When limiting the number of required user interactions, it’s important to specify the task, intent, and relevant constraints upfront in the first human turn. Providing well-specified, clear, and accurate task descriptions upfront can help maximize autonomy and intelligence while minimizing extra token usage after user turns. In contrast, ambiguous or underspecified prompts conveyed progressively over multiple user turns tend to relatively reduce token efficiency and sometimes performance.

## Code review harnesses

If your code-review harness was tuned for an earlier model, you might initially see lower recall on Claude Sonnet 5. This is likely a harness effect, not a capability regression. When a review prompt says things such as “only report high-severity issues,” “be conservative,” or “don’t nitpick,” Claude Sonnet 5 might follow that instruction more faithfully than earlier models did: it might investigate the code just as thoroughly, identify the bugs, and then not report findings it determines to be below your stated bar. This can show up as the model doing the same depth of investigation but converting fewer investigations into reported findings, especially on lower-severity bugs. Precision typically rises, but measured recall can fall even though the model’s underlying bug-finding ability has improved.

Some recommended prompt language:

```text wrap
Report every issue you find, including ones you are uncertain about or consider low-severity. Do not filter for importance or confidence at this stage - a separate verification step will do that. Your goal here is coverage: it is better to surface a finding that later gets filtered out than to silently drop a real bug. For each finding, include your confidence level and an estimated severity so a downstream filter can rank them.
```

This prompt can be used without having an actual second step, but moving confidence filtering out of the finding step often helps. If your harness has a separate verification, deduplication, or ranking stage, tell the model explicitly that its job at the finding stage is coverage rather than filtering.

If you do want the model to self-filter in a single pass, be concrete about what the reporting threshold is rather than using qualitative terms such as “important”: for example, “report any bugs that could cause incorrect behavior, a test failure, or a misleading result; only omit nits like pure style or naming preferences.”

Iterate on prompts against a subset of your evals or test cases to validate recall or F1 score gains.

## Computer use

Claude Sonnet 5 supports computer use through the `computer_toolset_20260801` toolset and the `computer_20251124` tool version. It also supports the [browser use tool](https://platform.claude.com/docs/en/agents-and-tools/tool-use/browser-use-tool) (`browser_toolset_20260801`) for tasks inside webpages. [Computer use](https://platform.claude.com/docs/en/agents-and-tools/tool-use/computer-use-tool) capability works across resolutions, up to a maximum resolution of 2576px / 3.75MP. Internal computer use testing shows that sending images at 1080p provides a good balance of performance and cost.

For particularly cost-sensitive workloads, 720p or 1366×768 are lower-cost options with strong performance. Conduct your own testing to find the ideal settings for your use case; experimenting with effort settings can also help tune the model’s behavior.