---
title: Prompting Claude Sonnet 5.5
url: https://platform.claude.com/docs/en/build-with-claude/prompt-engineering/prompting-claude-sonnet-5-5
description: "Prompting patterns specific to Claude Sonnet 5.5: effort, initiative and scope, running without up-front thinking, JSON output, progress updates, tool use, mid-turn messages, coding verification, tool calls, visual inputs, and refusals."
---

This guide covers the prompting patterns specific to Claude Sonnet 5.5. For the model’s specifications, see [Claude Sonnet 5.5](https://platform.claude.com/docs/en/models/sonnet-5-5/overview). For techniques that apply across all current Claude models, see [Prompting best practices](https://platform.claude.com/docs/en/build-with-claude/prompt-engineering/claude-prompting-best-practices).

Existing Claude Sonnet 5 prompts should perform well without changes, and the patterns in [Prompting Claude Sonnet 5](https://platform.claude.com/docs/en/build-with-claude/prompt-engineering/prompting-claude-sonnet-5) remain a reasonable starting point. For the hardest long-horizon work, an Opus model is the better choice. Start with the section that matches what you observe:

* Unsure which effort level to run, or turns run longer or shorter than they did on Claude Sonnet 5: [Calibrate effort](https://platform.claude.com/docs/en/build-with-claude/prompt-engineering/prompting-claude-sonnet-5-5#calibrate-effort)
* The model stops to check in before a coding task is done, or does more than you asked: [Steer initiative and scope](https://platform.claude.com/docs/en/build-with-claude/prompt-engineering/prompting-claude-sonnet-5-5#steer-initiative-and-scope)
* Your integration runs with thinking off today: [Running without up-front thinking](https://platform.claude.com/docs/en/build-with-claude/prompt-engineering/prompting-claude-sonnet-5-5#running-without-up-front-thinking)
* JSON answers to tasks that need a few steps of working out are wrong or don’t parse: [Reasoning tasks with JSON output](https://platform.claude.com/docs/en/build-with-claude/prompt-engineering/prompting-claude-sonnet-5-5#reasoning-tasks-with-json-output)
* Long agentic turns look silent: [User-facing progress updates](https://platform.claude.com/docs/en/build-with-claude/prompt-engineering/prompting-claude-sonnet-5-5#user-facing-progress-updates)
* The model answers from its training knowledge when a search would catch details that have changed: [Tool use in chat and knowledge work](https://platform.claude.com/docs/en/build-with-claude/prompt-engineering/prompting-claude-sonnet-5-5#tool-use-in-chat-and-knowledge-work)
* Messages users send mid-task are ignored or treated as injected text: [Mid-turn user messages](https://platform.claude.com/docs/en/build-with-claude/prompt-engineering/prompting-claude-sonnet-5-5#mid-turn-user-messages-and-task-budgets)
* Code changes are reported as done without a test or build run: [Verification on coding tasks](https://platform.claude.com/docs/en/build-with-claude/prompt-engineering/prompting-claude-sonnet-5-5#verification-on-coding-tasks)
* The model calls a tool with the wrong letter case or passes a parameter under a slightly different name: [Tolerant tool-call handling](https://platform.claude.com/docs/en/build-with-claude/prompt-engineering/prompting-claude-sonnet-5-5#tolerant-tool-call-handling)
* Answers about dense charts or technical drawings miss detail: [Tools for complex visual inputs](https://platform.claude.com/docs/en/build-with-claude/prompt-engineering/prompting-claude-sonnet-5-5#tools-for-complex-visual-inputs)
* Requests return `stop_reason: "refusal"`: [Safeguard refusals](https://platform.claude.com/docs/en/build-with-claude/prompt-engineering/prompting-claude-sonnet-5-5#safeguard-refusals)

## Calibrate effort

[Effort](https://platform.claude.com/docs/en/build-with-claude/effort) is the main control for how much Claude Sonnet 5.5 thinks, and with it quality, latency, and cost. Its levels are recalibrated: a level doesn’t produce the same amount of thinking as the same level on Claude Sonnet 5. Run a fresh sweep against your own evals rather than carrying over the setting you used on Claude Sonnet 5. Start at `high`, the default on the Claude API, unless your workload is agentic or latency-sensitive. For agentic coding and multistep tool use, start at `medium` for well-specified tasks and move to `high` for harder or longer ones. For chat and other latency-sensitive work, start at `medium` or `low`, because higher effort means a longer wait before the reply starts. Raise effort if quality needs it.

Lower effort also changes how the model completes agentic work. At `low`, it keeps its thinking short and can skip verifying a change. See [Verification on coding tasks](https://platform.claude.com/docs/en/build-with-claude/prompt-engineering/prompting-claude-sonnet-5-5#verification-on-coding-tasks). At `low` and `medium`, on long agentic tasks, it’s more likely to stop and check in with the user before it completes its work. See [Steer initiative and scope](https://platform.claude.com/docs/en/build-with-claude/prompt-engineering/prompting-claude-sonnet-5-5#steer-initiative-and-scope).

Three adjustments help:

* Set `max_tokens` with room for thinking and the reply you expect. Thinking counts toward `max_tokens` even when thinking content isn’t returned to you. A limit sized for a request without thinking can cut the reply off. For agentic coding, set `max_tokens` to 128,000, the model’s maximum, and [stream](https://platform.claude.com/docs/en/build-with-claude/streaming) the response.
* Reserve `xhigh` and `max` for work where you’ve measured a quality gain, because thinking and replies get much longer there. At those levels, `between_tools` isn’t accepted, so up-front thinking can’t be turned off.
* To get less thinking, lower the effort level. Asking the model in the system prompt to think less doesn’t reliably reduce its thinking.

Changing the top-level `effort` value between requests invalidates the prompt cache. To change the level partway through a conversation, use a [per-message effort](https://platform.claude.com/docs/en/build-with-claude/effort-per-message) change instead, which keeps the cache. Per-message effort is in beta. A change holds for every later turn until another one replaces it. For example, in an interactive session at `low`, add a change to `high` before the user’s hard problem, and a change back to `low` after Claude answers it. Per-message effort changes need adaptive thinking. With `between_tools`, they return a 400 error, as [Running without up-front thinking](https://platform.claude.com/docs/en/build-with-claude/prompt-engineering/prompting-claude-sonnet-5-5#running-without-up-front-thinking) explains.

## Steer initiative and scope

How far Claude Sonnet 5.5 goes on its own depends on the effort level and the request. At lower effort, it sometimes checks in before a coding task is done. At higher effort, or on an open-ended request, it can do more than you asked. Steer it with the effort level and with instructions in your system prompt.

**Carrying work through.** On agentic coding tasks at `low` and `medium` effort, the model sometimes checks in before the work is done. It might pause to confirm a plan, ask a question it could answer itself, or stop after one part of a multipart task to ask whether to continue. Try a higher effort level first. To keep the model working without changing effort, add this to your system prompt:

```text wrap
Keep working until everything the user asked for is done, and only stop to ask when you can't go on without the user or before a risky step.

When the work the user asked for is done and checked, stop and report. Don't add features, tests, files, docs, or refactors that weren't asked for. If you think one would help, mention it at the end instead of doing it.
```

With this prompt, the model carries more of the work through at `low` and `medium` effort, so sessions at those levels run longer and cost more. The prompt doesn’t replace your own rules about risky or irreversible actions. Keep those rules in your system prompt.

**Unrequested additions when coding.** The model tends to add tests, documentation, and small supporting files that fit your repository’s conventions, even when you don’t ask for them. It does this at every effort level, and more at higher effort. The requested change itself stays close to what was asked. Most teams will welcome this. If you prefer changes limited to what was explicitly requested, add only the second paragraph of that prompt, which starts “When the work the user asked for is done.” At `xhigh` and `max` effort, that paragraph reduces these additions and makes changes smaller overall.

**Thoroughness at `xhigh` and `max` effort.** At these levels the model is especially thorough. After it completes a task, it can start its own rounds of review and verification, sometimes with subagents if your harness provides them. It can also make related fixes it noticed along the way. This takes more time and tokens, so run routine work at `high` or below, where it’s rare. If you do want that extra thoroughness of these effort levels, but want to direct it to the task itself, add this to your system prompt:

```text wrap
When the work the user asked for is done and its checks pass, stop and report. Don't start extra rounds of review or hardening on your own, and don't launch reviewer subagents unless the user asked for a review. If you think a deeper review is worth doing, say so at the end.
```

In testing on coding tasks at `max` effort, this stopped the model from launching reviewer subagents and cut session cost by about a third, with no change in quality. It makes self-started review rounds by the main agent less frequent but doesn’t remove them entirely.

**Open-ended requests.** When a request is open-ended, for example “show me what you can do with this,” the model can start building a presentation, report, or video when you only wanted ideas. If you want ideas or a plan first, say so in the request, or add this to your system prompt:

```text wrap
When the user asks for ideas, options, or a plan, give them that and stop. Don't start building or changing anything until they say to go ahead.
```

## Running without up-front thinking

To run Claude Sonnet 5.5 without up-front thinking, send `thinking: {"type": "between_tools"}`. It’s the lowest thinking setting on this model, and it’s accepted at `high` effort or below. If your integration runs with thinking off today, switch it to `between_tools` and check these points:

* **Send `between_tools` at `high` effort or below.** At `xhigh` or `max` effort, a request with `between_tools` returns a 400 error. With `between_tools`, effort also can’t change mid-conversation: a per-message `output_config.effort` that differs from the level in effect returns a 400 error. To vary effort for each turn, use adaptive thinking. With `between_tools`, remove any instruction that tells the model not to think. Such instructions make it more likely that the model writes internal XML tags in its visible output.
* **Read the response by block type.** With adaptive thinking, a response can start with a `thinking` block, whose `thinking` field is empty under the default `display: "omitted"`. With `between_tools`, a response can start with a progress-update `thinking` block. Don’t assume the first content block is text.
* **Pass back the `thinking` blocks unchanged.** With `between_tools`, notes the model writes between tool calls still come back as `thinking` blocks when they run longer than a sentence or two. Each block carries a summary of the note. Pass them back unchanged with the rest of the assistant turn. A block you send back gives the model the full note it wrote, not the summary.
* **Use adaptive thinking for reasoning tasks without tools.** In a request without tools, `between_tools` means the model answers without thinking first. For tasks that need a few steps of working out, use adaptive thinking instead. See [Reasoning tasks with JSON output](https://platform.claude.com/docs/en/build-with-claude/prompt-engineering/prompting-claude-sonnet-5-5#reasoning-tasks-with-json-output).

## Reasoning tasks with JSON output

This section applies when you ask Claude Sonnet 5.5 for a JSON answer to a task that needs a few steps of working out. Examples include totaling figures from a document, applying a rule, or ranking items. On tasks like these, the model often answers without thinking first, particularly at `low` and `medium` effort. What helps depends on how you request JSON. Use [structured outputs](https://platform.claude.com/docs/en/build-with-claude/structured-outputs) where they’re available. The response text is then JSON that matches your schema, so there’s nothing to parse.

With structured outputs, the response text holds only the JSON, so the model can work the problem out only in its thinking. When it skips thinking, it can be less accurate on these tasks. These changes help keep accuracy high.

**Ask the model to think first.** With adaptive thinking, add this line to the end of your system prompt:

```text wrap
Think the problem through before you answer.
```

With this line, the model more often thinks before it answers. At `high` effort, the line brings accuracy close to what the model reaches at `xhigh`, for a modest increase in output tokens. At `low` and `medium` effort, it raises accuracy, though not to what the model reaches at `high`, and the increase in output tokens is larger.

**Or use `xhigh` effort.** With adaptive thinking, `xhigh` gives the highest accuracy on these tasks even without the line. It uses more output tokens than `high`.

**Use adaptive thinking rather than `between_tools`.** In a request without tools, the model doesn’t think before it answers under `between_tools`. The line has no effect there, and accuracy on these tasks is lower. Use adaptive thinking for these requests, with the steps in this section. In testing, splitting the request in two, one request for the answer and one for the JSON, led to high answer accuracy and JSON compliance, but at very high cost and latency.

With structured outputs at `low` and `medium` effort, the model occasionally keeps thinking until it reaches `max_tokens`. At `high` effort and above, this almost never occurs. Treat any response whose `stop_reason` is `"max_tokens"` as failed, even if its text holds valid JSON, and retry. Set `max_tokens` high enough for the thinking and the JSON, as [Calibrate effort](https://platform.claude.com/docs/en/build-with-claude/prompt-engineering/prompting-claude-sonnet-5-5#calibrate-effort) describes, but no higher than you’re willing to spend on one attempt.

If you can’t use structured outputs, ask for JSON in the prompt instead. The model then often works the problem out in the response text and writes the JSON at the end. The JSON usually holds the right answer, but a parser that expects the whole response to be JSON fails. Two things help:

* **Parse the last JSON value in the response.** Read only the `text` blocks, and treat a response whose `stop_reason` is `"max_tokens"` as failed. Starting at each `{` or `[`, try to parse a JSON value. When one parses, continue from the end of that value, so values nested inside it aren’t counted on their own. Keep the last value found. Don’t take everything from the first `{` to the last `}`. The model occasionally writes a draft before its final JSON, and that range would include both. If your answer is several JSON values in a row, such as one record on each line, keep the last run of values separated only by spaces, commas, or line breaks. Check that the result has the fields you expect, and retry once if it doesn’t. In testing, this made nearly every response usable without changing its accuracy.
* **Also consider `xhigh` effort with adaptive thinking.** The model then works the problem out in its thinking and nearly always returns the JSON alone. Total output tokens stay about the same as at `high`, because the working moves from the response text into the thinking.

## User-facing progress updates

Between tool calls, Claude Sonnet 5.5 writes user-facing notes about what it just found and what it’s doing next. Notes longer than a sentence or two come back as [progress-update `thinking` blocks](https://platform.claude.com/docs/en/build-with-claude/thinking/progress-updates). Shorter remarks stay `text`. At the default `thinking.display`, a progress-update block’s text is empty, so a client that renders only `text` blocks can look silent during a long agentic turn. This matters most in chat interfaces and other products where the user follows the model’s work in real time.

### Show the model’s notes

To show users a summary of each note, render each `thinking` block that has text. How you get that text depends on the thinking type:

* **Adaptive thinking:** Set `display` (ruby: `display_`; csharp, go: `Display`) to `"updates"` and send the `thinking-display-updates-2026-08-18` beta in the [`anthropic-beta` header](https://platform.claude.com/docs/en/api/beta-headers).
* **[No up-front thinking](https://platform.claude.com/docs/en/build-with-claude/prompt-engineering/prompting-claude-sonnet-5-5#running-without-up-front-thinking) (`between_tools`):** The blocks already hold their summaries. Don’t send `display` (ruby: `display_`; csharp, go: `Display`), because any `thinking` (csharp, go: `Thinking`) field besides `type` returns a 400 error with `between_tools`.

### Send exact text through a tool

Sometimes the model needs to show the user exact text partway through a long turn, such as a code snippet or a question it needs answered. For that case, give it a tool for sending the user a message. Tell the model to use that tool only for such content. Declare the tool in the first request of the session, so the `tools` (csharp, go: `Tools`) list doesn’t change later.

### Ask for updates at set points

Remove any instruction that holds updates back, such as “hold all findings for the final response.” Then, if you want updates at set points, say so in the system prompt. For example, ask for a line on what the model is about to do before its first tool call and a short recap at the end. The model follows instructions like this, and the updates help most in human-in-the-loop work.

### Remind the model during long silences

If long tool-calling turns still go quiet for longer than you want, your harness can prompt an update. Have it count consecutive tool-calling steps that send the user no text or progress update. After several in a row, for example five, append a one-turn reminder after the latest tool results. Send it as a [turn-scoped system message](https://platform.claude.com/docs/en/build-with-claude/mid-conversation-system-messages#turn-scoped-system-messages) (in beta), with text such as the following:

```text wrap
The user hasn't heard from you in a while: say in a few words what you're doing, then continue.
```

At `high` effort, when the model has a tool for messaging the user, this reminder brings more frequent updates and shortens the longest silences, with no measurable change in task quality. When you send reminders, follow these rules:

* **Stop after two or three if the turn stays quiet.** The model can treat frequent harness text after tool results as a [possible prompt injection](https://platform.claude.com/docs/en/build-with-claude/prompt-engineering/prompting-claude-sonnet-5-5#mid-turn-user-messages-and-task-budgets).
* **Leave each reminder in the conversation history on later requests.** This keeps the prompt cache and [preserved thinking](https://platform.claude.com/docs/en/build-with-claude/preserved-thinking) intact.

## Tool use in chat and knowledge work

On chat and knowledge-work tasks, Claude Sonnet 5.5 sometimes answers from its training knowledge when a web search would catch details that have changed. Examples include what is allowed, required, or charged.

First, check your prompt for language that discourages tool use, such as “only use tools when strictly necessary” or “minimize tool calls,” and remove it. Then, if your product gives the model a search tool, add this to your system prompt:

```text wrap
Use the search tool to check specifics that may have changed since your training, such as what is allowed, required, or charged, even when you feel confident. For researched work such as a report or a comparison, gather current sources rather than writing from your training knowledge.
```

This matters most for research and support products, where answers depend on current details.

## Mid-turn user messages

Claude Sonnet 5.5 is trained to resist indirect prompt injection, meaning malicious instructions that arrive through tool results and other content it reads during a task. Sometimes it treats a genuine user message as a possible injection. Suppose a message the user typed mid-task reaches the model as a [mid-conversation system message](https://platform.claude.com/docs/en/build-with-claude/mid-conversation-system-messages) placed directly after a tool result, or inside a `tool_result` block. The model can then tell the user that the tool result contained text posing as a message from them, and ignore the message or ask the user to confirm it.

A token countdown that your harness adds after every tool result can cause this. So can letting users send messages while the model is partway through a multistep turn, or having your harness add instructions or context after the tool results on every step. In each case, text arrives right after the tool results. With a countdown or per-step instructions, that can occur on every tool call. An occasional one-turn reminder, such as the one in [User-facing progress updates](https://platform.claude.com/docs/en/build-with-claude/prompt-engineering/prompting-claude-sonnet-5-5#user-facing-progress-updates), arrives far less often. If you see this reaction to a reminder of your own, send the reminder less often. To avoid the misread:

* Never put user text inside a `tool_result` block. The model misreads that placement most often.
* Deliver mid-turn user input as a user turn. Append the user’s words as a text block in the user message that carries the `tool_result` blocks, after the last `tool_result`.
* Keep harness notices, such as reminders, in a separate mid-conversation system message after the user’s words. Never put a notice and the user’s words in the same block.
* In interactive sessions where users can type mid-turn, don’t add your own token or budget countdown after tool results. [Task budgets](https://platform.claude.com/docs/en/build-with-claude/task-budgets) (in beta) add a similar countdown, but they haven’t been seen to cause this misread. If you see the misread while a task budget is set, try the session without one.

## Verification on coding tasks

On agentic coding tasks, Claude Sonnet 5.5 generally checks its work before it reports a change as done. At `low` effort, though, it sometimes reports a change as done without running a check that exercises it. For example, it might skip the project’s tests because the project’s dependencies aren’t installed.

If you see changes reported as complete without test or build output in the transcript, add this paragraph, or one like it, to the system prompt. At `low` effort, it makes skipped or superficial checks rare, with no measurable change in task quality and only a slightly higher cost per task:

```text wrap
When you change code that can be run, built, or type-checked, run a real check that exercises the change before reporting it done: the project's tests, type-checker, or build, or the changed command itself. A syntax-only check, or a check command that failed to start, does not count; if all that is missing is the project's declared dependencies, install them with its own package manager and lockfile (for example, npm install or pip install -r requirements.txt), never through sudo or the system package manager, unless told not to. Only if no real check can run here, say which one you did not run and why instead of reporting the change as done.
```

## Tolerant tool-call handling

Claude Sonnet 5.5 occasionally calls a declared tool by a name that differs only in letter case, such as `bash` for `Bash`. It can also pass a known parameter under a slightly different name. Rather than treating such a call as a fatal error, have your harness handle it in one of two ways:

* Accept the call when the match is unambiguous, even if the letter case is wrong.
* Return a `tool_result` with `is_error: true` that states the exact expected name. The model usually corrects the call on its next turn. See [Handling errors with `is_error`](https://platform.claude.com/docs/en/agents-and-tools/tool-use/handle-tool-calls#handling-errors-with-is-error).

## Tools for complex visual inputs

For dense charts and technical drawings, give Claude Sonnet 5.5 a way to crop, zoom, or run code on the image. With such tools, the model reads these inputs markedly more accurately. On charts, the tools help at every effort level. On technical drawings, they help only from `high` effort up, and most at `xhigh` and `max`. For charts, adding tools helps more than raising effort: in testing, with tools at `high` effort, the model read charts more accurately than without tools at `max` effort, at a fraction of the cost. The [crop tool recipe](https://platform.claude.com/cookbook/multimodal-crop-tool) has a working tool definition.

## Safeguard refusals

Claude Sonnet 5.5 runs safety classifiers that can decline a request. A decline arrives as a normal response with `stop_reason: "refusal"`, and `stop_details.category` names the [refusal category](https://platform.claude.com/docs/en/build-with-claude/refusals-and-fallback/reference/categories):

* `cyber`: the request could enable cyber harm, such as malware or exploit development. Finding vulnerabilities in source code is allowed. High-risk dual-use cybersecurity work isn’t allowed.
* `bio`: the request could enable biological harm, such as dangerous lab methods. Everyday health and educational questions aren’t affected.
* `frontier_llm`: the request might involve work that could speed up frontier AI development.
* `reasoning_extraction`: the request asks the model to reproduce its internal reasoning in the response text.
* `general_harms`: the request falls under another usage-policy area. Benign work can also trigger this category.

If the `cyber` classifier blocks your organization’s legitimate security work, you can apply to the [Cyber Verification Program](https://support.claude.com/en/articles/14604842). If the `bio` classifier blocks your organization’s life sciences work on the Claude API, you can apply to the [Life Sciences Verification Program](https://www.anthropic.com/news/life-sciences-verification-program).

[Server-side fallback](https://platform.claude.com/docs/en/build-with-claude/refusals-and-fallback/server-side-fallback) (in beta) can retry a declined request on another model. With `fallbacks: "default"`, the API retries `cyber` and `frontier_llm` declines on Claude Sonnet 5. It doesn’t retry `bio`, `reasoning_extraction`, or `general_harms` declines. For what a declined request costs, see [Refusals and fallback pricing](https://platform.claude.com/docs/en/build-with-claude/refusals-and-fallback/pricing).

If your prompts ask the model to include its reasoning in the response, remove those instructions, because they invite `reasoning_extraction` declines. With adaptive thinking, read the reasoning from [summarized thinking](https://platform.claude.com/docs/en/build-with-claude/thinking/reference/blocks#summaries) blocks instead (`display: "summarized"`). You can still ask for a short explanation of the answer or a summary of the actions taken; see [Reasoning extraction](https://platform.claude.com/docs/en/build-with-claude/refusals-and-fallback/reference/categories#reasoning-extraction).